# Authorization
Source: https://modelcontextprotocol.io/docs/2026-07-28/tools/inspector/authorization

How the MCP Inspector performs OAuth, re-authorizes mid-session, and shares tokens between its clients

Remote MCP servers usually require authorization. The Inspector implements the full [authorization](/specification/2026-07-28/basic/authorization) flow in all three clients, sharing the resulting tokens on disk so a login done once is usable everywhere.

## The flow, end to end

**1. Connect, and get refused**

The Inspector connects to the server URL. The server answers `401`. When the
response carries a `WWW-Authenticate` header, it points at the
protected-resource metadata URL (`resource_metadata`) and, optionally, the
scopes the request requires.

**2. Discover the authorization server**

The Inspector fetches the server's [protected-resource and
authorization-server
metadata](/specification/2026-07-28/basic/authorization/authorization-server-discovery)
to learn the endpoints and the supported grants.

**3. Register or identify the client**

The Inspector identifies itself to the authorization server through
whichever mechanism is configured: [dynamic client
registration](/specification/2026-07-28/basic/authorization/client-registration#dynamic-client-registration),
a pre-registered static client (`--client-id` / `--client-secret`), a
[Client ID Metadata
Document](/specification/2026-07-28/basic/authorization/client-registration#client-id-metadata-documents)
(`--client-metadata-url`), or an [enterprise-managed
IdP](/extensions/auth/enterprise-managed-authorization).

**4. Authorize in the browser**

The Inspector opens the authorization URL. You sign in and consent.

**5. Receive the callback**

The authorization server redirects to the Inspector's callback URL, carrying
the authorization code.

**6. Exchange and retry**

The code is exchanged for tokens, the tokens are persisted, and the original
connect is retried. For a [mid-session
challenge](#mid-session-re-authorization), the CLI retries the refused
request automatically, and the web client asks you to retry the action.

![](https://mintcdn.com/mcp/gk28X8wi_tbRYzej/images/inspector/auth-connection-info.png?fit=max\&auto=format\&n=gk28X8wi_tbRYzej\&q=85\&s=01a8d11058c2d33e0069b8dec98591b5)

Connection Info after a completed OAuth flow: the authorization status, the dynamically registered client, and the granted scopes.

## Callback URLs

The web app listens for the OAuth callback on its own URL, while the CLI and TUI deliberately share a second one:

| Surface | Default callback | Why |
| - | - | - |
| **Web** | `<origin you opened the Inspector at>/oauth/callback`, by default `http://127.0.0.1:6274/oauth/callback` | The main app server already has an HTTP listener. Copy the exact value from the **Redirect URI** field in Server Settings. The path can be changed (see below). |
| **CLI** | `http://127.0.0.1:6276/oauth/callback` | A dedicated loopback listener, so it doesn't collide with a running web Inspector. |
| **TUI** | `http://127.0.0.1:6276/oauth/callback` | The same listener as the CLI. |

**Register `http://127.0.0.1:6276/oauth/callback`** on any IdP that requires pre-registered redirect URIs before using the CLI or TUI. A predictable default is the point: you register once and reuse it.

For the CLI and TUI, override it with `--callback-url` or `MCP_OAUTH_CALLBACK_URL`. The web callback always follows the page's origin, so `localhost` and `127.0.0.1` produce different redirect URIs there too. Its **path** is configurable: when your registration lists a different same-origin path (a Client ID Metadata Document that registers `/callback`, say), set **Client Settings → OAuth Redirect → Callback path**, and the web client sends and listens on `<origin><path>` instead. It is saved as `oauthCallbackPath` in `client.json`, and must be a plain path starting with `/` that is not `/` itself, does not end in a file name with an extension, does not start with `/api`, and is not `/healthz`.

The CLI and TUI listener acts only on the flow in progress. A callback whose `state` belongs to another flow, a repeat callback, or a request to the wrong path is ignored, and the browser gets a page saying sign-in has not finished rather than one claiming it did.

> [!WARNING]
>
> The callback URL **must bind a loopback host**: `localhost`, `127.0.0.0/8`, or
> `[::1]`. The listener receives the authorization code over plaintext `http`,
> so a non-loopback host is rejected with an error and there is no flag to
> override that. If your browser runs on a different machine, forward the
> callback port to it, or complete the login in a web Inspector instead:
> `--print-handoff` (below) prints a `portForwardCmd` for the web Inspector's
> ports.

> [!NOTE]
>
> Redirect URIs must match your registration **exactly**. `http://localhost:6276/...` and `http://127.0.0.1:6276/...` are different URIs to an authorization server, even though they reach the same listener.
>
> Only one process can hold the default port at a time; a second concurrent flow fails with `EADDRINUSE`. Use a different fixed port per instance, or `http://127.0.0.1:0/oauth/callback` for an OS-assigned ephemeral port when your authorization server supports dynamic redirect-URI registration.

## Where credentials live

| File | Contents |
| - | - |
| `~/.mcp-inspector/storage/oauth.json` | Non-secret OAuth state (discovery metadata, PKCE verifiers, granted scope, public client ids), keyed by canonicalized server URL. Written owner-only. |
| `~/.mcp-inspector/storage/client.json` | Install-level client settings (client metadata URL, enterprise IdP, web callback path). The same file the web client's **Client Settings** dialog writes. |
| The server's `oauth` block in the [catalog file](/docs/2026-07-28/tools/inspector/configuration#catalog-file-format) | Per-server client id/secret, scopes, the enterprise-managed flag, [DPoP](#dpop-sender-constrained-tokens), and the [step-up](#mid-session-re-authorization) policy. |

The path to `oauth.json` is resolved in order: `MCP_INSPECTOR_OAUTH_STATE_PATH`, then `<MCP_STORAGE_DIR>/oauth.json` (see [Environment variables](/docs/2026-07-28/tools/inspector/configuration#environment-variables)), then the default above. All three clients resolve it the same way. Command-line `--client-id` / `--client-secret` / `--client-metadata-url` override `client.json`.

The secrets themselves (access and refresh tokens, client secrets and private keys, registration access tokens, IdP session tokens, and DPoP keys) are not in `oauth.json`. They go to the [secret store](/docs/2026-07-28/tools/inspector/configuration#where-secrets-are-stored), which is the OS keychain when one is reachable. `MCP_INSPECTOR_PERSIST_TOKENS` limits which acquired tokens are kept: `all` (default), `access` (no refresh tokens), or `none` (re-authorize every run). See [Secret store variables](/docs/2026-07-28/tools/inspector/configuration#secret-store-variables).

## Mid-session re-authorization

A server can refuse a *single* request mid-session with a `401` or a `403 insufficient_scope`, and the Inspector handles both without dropping the connection:

* **Re-authorization**: the token expired or was revoked. The Inspector parses the `WWW-Authenticate` challenge (a `DPoP`-scheme challenge is read the same way as a `Bearer` one) and re-runs the flow, then retries the failed request.
* **Step-up**: the request needs scopes the current token doesn't carry. The Inspector re-authorizes for the union of the held and required scopes, so the new token covers everything the old one did plus the newly required scopes.

In the **web** client, re-authorization shows a **Re-authentication required** banner, and step-up opens an **Additional permissions required** dialog listing the scopes, which you confirm with **Authorize**. Each server's **Insufficient-scope response** setting can turn step-up off so the `403` surfaces as an error instead. In the **CLI**, step-up prompts on stderr:

```
Proceed with step-up authorization? [y/N]
```

Answer **y** to continue. Piped input works (`echo y | ...`), as long as it's newline-terminated or stdin closes. **N**, or EOF with no answer, declines. A non-TTY stdin that sends nothing within 5 seconds fails with `auth_required`, which is distinct from an explicit decline. Enterprise-managed step-up re-mints silently, with no prompt.

## DPoP (sender-constrained tokens)

The Inspector can request [DPoP](https://datatracker.ietf.org/doc/html/rfc9449)-bound tokens, as defined for MCP by the experimental [DPoP extension](https://github.com/modelcontextprotocol/ext-auth/blob/main/specification/experimental/dpop.mdx). It is off by default and set per server:

| Client | How to turn it on |
| - | - |
| Web | **Use DPoP (sender-constrained tokens)** in Server Settings → OAuth Settings |
| CLI | `--dpop` |
| mcpdo | `mcpdo connect --dpop` |
| TUI | **X** on the Auth tab |
| File | `"oauth": { "dpop": true }` in the [catalog file](/docs/2026-07-28/tools/inspector/configuration#catalog-file-format) |

With it on, the Inspector generates one ES256 key per server and signs a DPoP proof on every token request. When the authorization server answers with `token_type: DPoP`, the token is presented under the `DPoP` scheme with a fresh proof on every request to the MCP server, and a `use_dpop_nonce` challenge is answered once. An authorization server that ignores the proof and returns Bearer tokens is unaffected.

The key is stored with the tokens and cleared with them: its private half goes to the secret store, never to `oauth.json`, and under `MCP_INSPECTOR_PERSIST_TOKENS=none` it is not persisted at all. The `DPoP` request header is redacted in the Network log like `Authorization`.

## Custom headers on OAuth requests

A server's custom `headers` are also sent on the OAuth requests the Inspector makes to **that server's own origin**: protected-resource and authorization-server discovery, client registration, the code exchange, refresh, and revocation. This keeps a deployment that routes by header (an `X-Environment: staging` selecting a tenant on one hostname) consistent between its MCP endpoint and the OAuth endpoints beside it.

They are never sent to any other origin. An authorization server elsewhere was named by the server under test, not by you, and custom headers often carry credentials. A header the request already sets is never replaced, and `Authorization`, `Cookie` and the framing and content-negotiation headers are never copied.

## Issuer checks

Authorization-server metadata must carry an `issuer` equal to the URL it was fetched for ([RFC 8414 §3.3](https://datatracker.ietf.org/doc/html/rfc8414#section-3.3)), and discovery fails with `Issuer mismatch in authorization server metadata` when it does not. Some providers publish a non-matching issuer on purpose: Microsoft Entra ID's multi-tenant `organizations` and `common` endpoints name a `{tenantid}` template. For an authorization server you trust, check **Skip issuer metadata validation** in Server Settings → OAuth Settings (`oauth.skipIssuerMetadataValidation` in the file). It is per server, never turned on for you, and relaxes metadata discovery only: the [RFC 9207](https://datatracker.ietf.org/doc/html/rfc9207) `iss` check on the authorization response still runs.

## Enterprise-managed authorization

With **enterprise-managed authorization** on for a server (`oauth.enterpriseManaged`), the Inspector signs you in at the enterprise IdP configured in Client Settings, exchanges that sign-in for an ID-JAG whose audience is the resource authorization server's advertised issuer, and redeems the ID-JAG at the resource authorization server. See the [extension](/extensions/auth/enterprise-managed-authorization) for the protocol.

* **Client authentication at the resource authorization server.** With a **Resource AS Client Private Key** (`oauth.clientPrivateKey`, a PKCS#8 PEM or a private JWK) the redemption uses `private_key_jwt` ([RFC 7523](https://datatracker.ietf.org/doc/html/rfc7523)) and sends no client secret. Otherwise a configured client secret is used, and with neither the client is public. The key is a secret, kept in the secret store like a client secret.
* **Pinning the resource authorization server.** **Resource AS Expected Issuer** (`oauth.expectedIssuer`) limits those client credentials to the authorization server you name. On a mismatch the Inspector stops before the ID-JAG exchange, so no ID-JAG is minted and no client credential is sent. While it is set, **Skip issuer metadata validation** is ignored for the server.
* **Transport rules.** Every enterprise-managed token request is refused unless its token endpoint is `https` (a loopback host may use `http`), and follows a redirect only when it stays on the token endpoint's own origin.
* **DPoP.** With [DPoP](#dpop-sender-constrained-tokens) on, the ID-JAG redemption is signed and the resulting token is presented with proofs. The IdP sign-in and the ID-JAG exchange are not signed.

## Non-interactive and CI runs

Interactive OAuth requires a TTY on **stdin or stderr**, or [`MCP_AUTO_OPEN_ENABLED=true`](/docs/2026-07-28/tools/inspector/configuration#environment-variables). Redirecting stderr into a pipe, as in `2>&1 | tee`, still works because stdin stays a TTY. When neither is true, which is the normal CI shape, the CLI fails fast with `auth_required` rather than waiting up to fifteen minutes for a callback nobody will complete.

For CI, be explicit:

```bash theme={null}
mcp-inspector --cli "$URL" --transport http --stored-auth-only --method tools/list
```

`--stored-auth-only` never starts interactive OAuth or step-up, never opens a browser, uses the shared store if a token is there, and fails immediately otherwise.

To see where a flow goes wrong, add `--oauth-debug` (the CLI, or `mcpdo connect`). Each OAuth step is printed to stderr as it happens, even under `--quiet`: the metadata URLs and their statuses, the client registration request and response, the authorization URL, and the token request and response. Tokens, codes, verifiers and client secrets are redacted.

## Handing off from the web client to the CLI

The common case: a human completed OAuth in the web Inspector on this machine, and now a script wants to use that token.

| Flag | Behavior |
| - | - |
| `--use-stored-auth` | Read the stored auth for `--server-url` and inject `Authorization: Bearer`. When a refresh token is stored, run the refresh grant first and inject the **fresh** token, persisting the rotation. Exits `3` (`no_stored_token`, listing the stored server URLs) when nothing matches. |
| `--wait-for-auth <sec>` | Poll the state file until a token for `--server-url` appears, then inject it. Times out at `<sec>` with exit `3` (`auth_wait_timeout`). Use after handing a login off to a human. |
| `--list-stored-auth` | Print `{ oauthStatePath, storedServerUrls }` and exit without connecting. |
| `--print-handoff` | Print a JSON block (`deepLink`, `portForwardCmd`, `oauthStatePath`, `apiToken`) for `--server-url` and exit; this is everything a remote script needs to drive the browser side. |
| `--relogin` | Delete the stored OAuth for this server URL before connecting, and revoke the grant at the authorization server (skip with `--no-revoke`). HTTP/SSE only. |

A typical remote-VM sequence. It assumes a web Inspector is running on the VM with a known `MCP_INSPECTOR_API_TOKEN`, and the same value is exported in the shell below; without it, the handoff's `deepLink` carries no `autoConnect` token and the web client rejects it.

```bash theme={null}
# On the VM: print what the human needs in order to complete OAuth in their browser
mcp-inspector --cli --server-url https://api.example/mcp --print-handoff

# Then block until the token lands, and run the call with it
mcp-inspector --cli --transport http --server-url https://api.example/mcp \
  --wait-for-auth 120 --method tools/list
```

The `deepLink` in the handoff block navigates a browser straight to a *connected* Inspector; see [Deep links](/docs/2026-07-28/tools/inspector/web#deep-links).

> [!NOTE]
>
> Because the stored entry records no expiry, a stored refresh token is
> exercised on **every** `--use-stored-auth` run. With rotating (single-use)
> refresh tokens that opens two narrow failure windows: two concurrent
> invocations against the same state file can race for the token, and a crash
> between a successful refresh and the write-back leaves the rotated token
> unsaved. Both are unlikely; re-authorize in the web client to recover.

## Inspecting auth state

* **Web**: the Connection Info panel shows the authorization status, the client registration type, the client ID, granted scopes, and the access token, and offers **Clear OAuth state and disconnect** for the active server. A server with stored credentials, connected or not, also has a **Clear OAuth** button on its card in the server list, and a **Clear OAuth** icon in the header beside **Disconnect**. Each asks for confirmation, saying whether the grant will be revoked too.
* **TUI**: the **Auth** tab (`a`) shows the same fields, plus the access token's decoded (unverified) claims: issuer, audience, subject, scopes, and issued-at and expiry relative to now. It clears state the same way.
* **CLI**: `--list-stored-auth` shows what's on disk, and `--relogin` revokes and discards it and starts over.
* **mcpdo**: `mcpdo auth/show <url>` prints the decoded access-token claims (never the token), and `mcpdo auth/clear` clears stored state.

Clearing in the web client or TUI also revokes the grant at the authorization server ([RFC 7009](https://datatracker.ietf.org/doc/html/rfc7009)) unless the server's **Revoke tokens on clear** setting is off. Revocation uses the authorization-server metadata the OAuth flow stored, including metadata that came from discovery, and a grant is revoked only where the endpoint can be shown to belong to the issuer that minted it. A token bound to a different issuer is cleared without being revoked, and reported as such, rather than sent to a server that never issued it.