# CLI client
Source: https://modelcontextprotocol.io/docs/2026-07-28/tools/inspector/cli

Scripting the MCP Inspector: methods, output formats, exit codes, and CI recipes

Each CLI run connects to a server, invokes the single request you name with `--method`, prints the result, and exits. That makes it a good fit for CI pipelines, shell one-liners, and coding agents that need to verify a server change immediately.

```bash theme={null}
npx @modelcontextprotocol/inspector --cli node build/index.js --method tools/list
```

> [!TIP]
>
> Running several commands against the same server, or a flow that spans one
> session (tasks, subscriptions, elicitation)? The [mcpdo connection
> client](/docs/2026-07-28/tools/inspector/mcpdo) connects once and keeps the
> connection open between commands.

The examples below use the installed `mcp-inspector` binary. Without a global install, prefix each command with `npx @modelcontextprotocol/inspector` instead, as above.

## Choosing a server

The CLI accepts a positional command (stdio), a `--server-url` (HTTP/SSE), or a named server out of a catalog or config file:

```bash theme={null}
# stdio: everything positional is the command to spawn
mcp-inspector --cli node build/index.js --method tools/list

# HTTP
mcp-inspector --cli https://api.example.com/mcp --transport http --method tools/list

# From a file
mcp-inspector --cli --config ./mcp.json --server myserver --method tools/list
```

When the server comes from a file, its per-server settings (headers, timeouts, OAuth, [protocol era](/docs/2026-07-28/tools/inspector/protocol-eras), and roots) apply to the connection, resolved exactly as the TUI and web client resolve them. A `--header` flag overrides the file's headers for that run while leaving its timeouts and OAuth in place.

`MCP_CATALOG_PATH` names the default catalog only when the run has no ad-hoc target and no `--config` file, so a shell that exports it can still run one-off ad-hoc or `--config` invocations.

A server that publishes a [Server Card](#server-cards) can also be reached from it with `--server-card <url>`, which fills in the URL and headers.

Later examples abbreviate whichever of these forms you use, along with its `--transport` or `--config`/`--server` flags, as `<server>`.

> [!NOTE]
>
> **The config file is the only durable way to give a run its
> [roots](/specification/2026-07-28/client/roots):** there is no roots flag, and
> the CLI has no `roots/set` method. Roots configured for a server are
> advertised at connect, so a server that calls `roots/list` (as
> `@modelcontextprotocol/server-filesystem` does, to learn its allowed
> directories) gets them.

See [Configuration and flags](/docs/2026-07-28/tools/inspector/configuration) for `--catalog` vs. `--config`, the `--` separator, and the shared server-selection flags.

## Methods

| `--method` | Required companions | Notes |
| - | - | - |
| `initialize` | None | Connect-only probe: prints `serverInfo`, `protocolVersion`, `capabilities` and `instructions`. |
| `tools/list` | None | `--strict` turns its schema portability check into a gate (see [CI gates](#ci-gates)). |
| `tools/call` | `--tool-name`, plus optional `--tool-arg` / `--tool-args-json` | `--load` calls it repeatedly (see [Load testing](/docs/2026-07-28/tools/inspector/load-testing)). |
| `resources/list` | None | |
| `resources/read` | `--uri` | |
| `resources/templates/list` | None | |
| `resources/directory/read` | `--uri`, plus optional `--cursor` | One page at a time; pass back the previous page's `nextCursor`. |
| `prompts/list` | None | |
| `prompts/get` | `--prompt-name`, plus optional `--prompt-args` | |
| `logging/setLevel` | `--log-level` | Legacy era only; modern servers opt in per request instead. |
| `skills/list` | None | `--verify` checks the skills returned (see [CI gates](#ci-gates)). |
| `skills/get` | `--uri` | Same `--verify` option. |
| `events/list` | None | Every event type, across all pages (see [Events](#events)). |
| `events/poll` | `--event-name`, plus optional `--event-arg` / `--cursor` | One poll of one event type. |
| `server-card/check` | A card URL, an AI Catalog URL or a domain as the target | Check how a Server Card is hosted, **without connecting** (see [Server Cards](#server-cards)). |
| `servers/list` | None | Read the catalog **without connecting** to anything. |
| `servers/show` | `--server` | Same, for one entry. |
| `servers/add` | `--server`, plus a positional target or `--server-url` | Write the catalog without connecting (see [Editing the catalog](#editing-the-catalog)). |
| `servers/edit` | `--server`, plus what to change | Same. |
| `servers/remove` | `--server` | Same. |

Stream- or session-only methods (`logging/tail` and `events/stream`, for example) are rejected, since a process that exits can't hold a stream open.

Each method-specific flag (`--tool-name`, `--uri`, `--cursor`, `--event-name`, `--log-level`, and so on) applies only to the methods that take it. Giving one to any other method is a usage error (exit `1`) that names the methods it belongs to, rather than a flag that is silently ignored: `--cursor abc --method tools/list` fails instead of returning the first page every time.

With an ad-hoc stdio target, a flag the CLI doesn't define is forwarded to the server command. If it looks like a misspelled Inspector option, the CLI says so on stderr (`warning: --tool-agr was passed to the server; did you mean --tool-arg?`) and still runs.

### Passing arguments

`--tool-arg` takes `key=value`, and the tool's input schema decides how each value is typed:

* A property declared `"type": "string"` gets the text as typed: `zip=10001` sends `"10001"` and `version=1.10` sends `"1.10"`.
* A `number`, `integer`, `boolean`, `object` or `array` property is JSON-parsed, so `count=1` sends `1` and `options={"format":"json"}` sends an object. A value that doesn't parse to that type is a usage error (exit `1`) naming the key.
* A key the schema doesn't declare, or one with a union type, is JSON-parsed when it parses and sent as the text when it doesn't.
* `key=` is the empty string: it is sent as `""` to a string or undeclared property, and is a usage error for a typed non-string one.

Where a value is JSON-parsed, an integer past ±2^53 is refused rather than silently rounded; declare the property a string, or quote the value (`id='"12345678901234567890"'`), to send it as a string.

```bash theme={null}
mcp-inspector --cli <server> --method tools/call --tool-name mytool \
  --tool-arg key=value --tool-arg count=1 --tool-arg 'options={"format":"json"}'
```

`--tool-args-json` takes the whole argument object at once and skips the `key=value` parsing, so `{"zip":"10001"}` sends the string `"10001"` rather than a number. The schema conversion still applies to string values, so this only keeps a string a string when the schema types that property as a string (or doesn't declare it). The two flags are mutually exclusive:

```bash theme={null}
mcp-inspector --cli <server> --method tools/call --tool-name mytool \
  --tool-args-json '{"zip":"10001"}'
```

`--prompt-args` takes `key=value` too, but prompt arguments are always strings, so each value is sent verbatim: `price=1.50` sends `"1.50"` and `q=` sends `""`.

## Output

`--format text` (the default) pretty-prints for humans. `--format json` emits a single JSON object on stdout with no banners, so the whole output pipes cleanly:

```bash theme={null}
mcp-inspector --cli <server> --method tools/list --format json | jq '.result.tools[].name'
```

`-q` / `--quiet` reduces a run to its result: the payload on stdout, or the error envelope on stderr on failure. It drops status lines, advisory warnings and a stdio server's own stderr, but keeps anything you explicitly asked for (the `--strict` report, the `--oauth-debug` trace) and any OAuth prompt a human must answer. If a quiet run fails for a reason that isn't obvious, re-run it without `--quiet`.

`--output <path>` writes the result to a file instead of stdout. `--output-format json` (the default) writes the whole result, pretty-printed. `--output-format raw` writes the text of its text blocks, or the decoded bytes of a single image, audio or blob block, so an image tool saves as a viewable file; only `tools/call` and `resources/read` have a raw form.

```bash theme={null}
mcp-inspector --cli <server> --method tools/call --tool-name render_chart \
  --output chart.png --output-format raw
```

Everything the CLI prints from a server (tool and server names, descriptions, results, resources, error messages) is terminal-safe. Control characters in human-readable text are replaced with visible stand-ins (ESC shows as `␛`), and JSON output escapes them as `\uXXXX`, so a server can't rewrite your terminal, set your clipboard, or spoof the window title, and the parsed JSON is unchanged.

`--completion bash|zsh|fish` prints a shell completion script for `mcp-inspector` and exits without connecting. For example, `source <(mcp-inspector --cli --completion bash)`. Regenerate it after upgrading to pick up new flags.

## Probing MCP Apps

`--app-info` reports whether a tool ships an [MCP App](/extensions/apps/overview) UI (its `ui://` resource, CSP, and permissions) **without calling the tool**, so a pipeline can decide whether it needs a browser before invoking anything:

```bash theme={null}
# One tool -> one JSON line
mcp-inspector --cli <server> --method tools/call --tool-name my_tool --app-info
# {"hasApp":true,"toolName":"my_tool","resourceUri":"ui://...","csp":{...},"permissions":{...}}

# Every tool -> NDJSON, one line each, over a single connection
mcp-inspector --cli <server> --method tools/list --app-info | jq -c 'select(.hasApp)'
```

Exit codes distinguish the outcomes: a tool with an app exits `0`, one with no app exits `2`, and a missing tool exits `5`, so a typo isn't mistaken for "no app". A probe failure (unreadable UI resource, malformed `resourceUri`) is reported in a `resourceError` field rather than aborting, so one bad tool never kills a whole listing.

The CLI can't render an App, so by default it doesn't advertise the MCP Apps extension at `initialize`. A server that exposes its App tools only to clients claiming App support will then look app-less (exit `2`). Add `--advertise-apps` to claim the extension for that run.

> [!NOTE]
>
> `tools/list --app-info` always emits NDJSON (one line per tool) regardless of
> `--format`; `--format json` reshapes only the single-tool output of
> `tools/call --app-info`.

## Events

The [Events extension](/extensions/events/overview) (`io.modelcontextprotocol/events`) exists only on the 2026-07-28 protocol and later, so it needs `--protocol-era modern` (or a catalog entry with `protocolEra: "modern"`). Against a server that doesn't advertise it, or on a legacy connection, both methods fail with exit `1` and code `events_unsupported` without sending anything.

```bash theme={null}
# Every event type, across all pages
mcp-inspector --cli https://example.com/mcp --protocol-era modern --method events/list

# One poll: prints the events, the cursor to pass back next time,
# hasMore (poll again now) and nextPollMs (when to poll next)
mcp-inspector --cli https://example.com/mcp --protocol-era modern \
  --method events/poll --event-name deploy.completed \
  --event-arg region=us-west1 --cursor "$CURSOR"
```

`events/list` reports, under `excluded`, any type it left out because its `x-mcp-header` annotations are invalid. `events/poll` is a single request, not a poll loop: a script drives the loop by passing each result's `cursor` back as `--cursor`. Without `--cursor` the poll starts from now, so it returns nothing that happened before it. `--event-arg` values are JSON-parsed when they parse and sent as text when they don't. An unknown name, an excluded type, or a type that doesn't offer poll delivery is a usage error (exit `1`).

Push delivery (`events/stream`) is a long-lived subscription, so it isn't a one-shot method; use [`mcpdo events/stream`](/docs/2026-07-28/tools/inspector/mcpdo#events) instead.

## Server Cards

A [Server Card](/seps/2127-mcp-server-cards) (SEP-2127) describes a remote server's URL, headers and protocol versions in a JSON document at `<mcp-url>/server-card`. The CLI can connect from one, and can check how one is hosted.

### Connecting from a card

`--server-card <url>` connects to the server a card describes, so its URL and headers don't have to be copied by hand. The URL is a card URL, or an MCP endpoint URL, in which case its reserved `<url>/server-card` is tried. The card's remote replaces `--server-url` and the positional target, so `--server-card` can't be combined with either, nor with `--server`, `--config`, `--catalog`, or a method that makes no connection (`servers/*`, `server-card/check`).

The inputs the remote declares come from two flags:

* **`--header "<name>: <value>"`** fills a header the card leaves for you to fill. Header names match case-insensitively.
* **`--card-var <key>=<value>`** (repeatable) fills everything else: URL `{var}` templates, and the variables inside a header the card fixes.

```bash theme={null}
mcp-inspector --cli --server-card https://example.com/mcp/server-card \
  --header "X-Api-Key: $API_KEY" --card-var region=eu --method tools/list
```

* **Invalid input:** a required input that isn't given fails the run with exit `1`, naming every missing input and the flag that gives it. A value outside the card's `choices`, or a `--card-var` the remote doesn't declare, fails the same way. A value the card declares secret is masked as `********` in these errors and in the [error envelope](#exit-codes-and-error-envelopes) of any later failure, even when it sits in the URL path.
* **Extra headers:** a `--header` the card doesn't declare is still sent. A `--header` with the same name as a header the card fixes replaces it, and that header's template variables are then not asked for.
* **Several remotes:** without `--transport`, the first remote is used. `--transport http` or `--transport sse` picks the first remote of that type, and exits `1` if the card has none.
* **No card found:** if neither the URL nor its `/server-card` location has a card, the run exits `1` with code `usage`, listing the URLs it tried.
* **Card lookup failed:** a network error, a server error, or no answer within `--connect-timeout` exits `4` with code `server_card_unavailable`. An address the destination guard refuses exits `12` with code `fetch_refused`.

Discovery from a domain's AI Catalog isn't offered here, because choosing a catalog entry needs the web client's picker.

### Checking how a card is hosted

`--method server-card/check <target>` runs the [hosting checks](/docs/2026-07-28/tools/inspector/web#hosting-checks) and prints a per-check report without connecting to the server. The target is a card URL, an AI Catalog URL (any URL ending in `/.well-known/ai-catalog.json`), or a bare domain, whose catalog is looked up at `https://<domain>/.well-known/ai-catalog.json`. The first 20 cards a catalog lists are checked in turn, and any beyond them are reported as skipped.

```bash theme={null}
mcp-inspector --cli --method server-card/check https://example.com/mcp/server-card
mcp-inspector --cli --method server-card/check example.com --format json
```

For a local card served over plain HTTP that doesn't expose its `ETag` to browsers, the report reads:

```text theme={null}
Server Card hosting checks: http://localhost:3000/mcp/server-card
11 passed · 1 warning · 1 failed · 1 skipped

Document
  ✓ Reachable          200 on a plain GET
  ✓ Schema             Valid against the v1 Server Card schema
  ✓ Media type         application/mcp-server-card+json
  ⚠ HTTPS              Served over plain HTTP: local development only

CORS preflight
  ✓ Status             204
  ✓ Allow-Origin       *
  ✓ Allow-Methods      GET, HEAD, OPTIONS
  ✓ Allow-Headers      content-type, if-none-match (both requested)

CORS on GET
  ✓ Allow-Origin       *
  ✗ Expose-Headers     Missing ETag, so browser clients can't revalidate

Caching
  ✓ Cache-Control      public, max-age=3600
  ✓ ETag               "880bfa7d"
  ✓ 304 on revalidate  If-None-Match: "880bfa7d" → 304 Not Modified

Consistency
  – Live connection    Connect to compare the card with the live server

Requests
  GET http://localhost:3000/mcp/server-card → 200 · Plain GET
  OPTIONS http://localhost:3000/mcp/server-card → 204 · CORS preflight
  GET http://localhost:3000/mcp/server-card → 200 · GET with Origin
  GET http://localhost:3000/mcp/server-card → 304 · Revalidate
```

The groups are Document, CORS preflight, CORS on GET, Caching and Consistency. Consistency is always skipped here, because nothing is connected, and the web client's browser probe has no CLI equivalent. A `400`, `404`, `405`, `406` or `410` means no card is offered, and skips the rest. Skipped checks aren't failures, so that run exits `0`: in CI, a missing card or a mistyped URL passes unless you also check the report.

The run exits `15` (`server_card_check_failed`) when any check fails. Warnings, such as a wrong media type, plain HTTP or a different `Cache-Control`, don't fail it. The report goes to stdout only, so `--output` is refused; redirect stdout instead.

## Load testing a tool

`--load` calls one tool, or a weighted mix of tools, resources and prompts, repeatedly and concurrently, and prints a latency and error-rate summary in place of a result. [Load testing](/docs/2026-07-28/tools/inspector/load-testing) covers every flag, the summary's fields, thresholds for CI and the other run modes.

```bash theme={null}
# 20 calls in flight for 30 seconds; fail the job if p99 is above 250 ms
mcp-inspector --cli <server> --method tools/call --tool-name search \
  --tool-arg query=mcp --load --load-concurrency 20 --load-duration 30 --load-max-p99 250
```

A completed run exits `0` whatever its error rate, unless a threshold or baseline is set, which exits `10` on a breach. Ctrl+C prints the summary of what completed and exits `130`.

## Exit codes and error envelopes

Every non-zero exit maps to a stable failure class, so a caller can branch on *why* without scraping prose:

| Code | Meaning |
| - | - |
| `0` | Success. |
| `1` | The command line was refused (`usage`: a malformed or wrongly typed `--tool-arg`, invalid JSON, a missing, unknown or conflicting flag, an unsupported URL scheme), or something unexpected broke (`error`). A refusal with a more specific code keeps it, such as `store_unavailable` for an unreadable secret store or `events_unsupported`. |
| `2` | No MCP App found on the tool (`--app-info` probe). |
| `3` | Authentication failed or is required: a 401/403 or SDK authorization error (`auth_required`), an OAuth error from the authorization server (`oauth_error`, such as a declined consent or `invalid_grant`), no OAuth callback before the deadline (`oauth_timeout`), a declined step-up (`step_up_declined`), or a re-authorization that still lacks the required scopes (`insufficient_scope`). |
| `4` | Server unreachable (DNS, connection refused, timeout, `fetch failed`), or a `--server-card` card that couldn't be fetched (`server_card_unavailable`). |
| `5` | The server said no: `tools/call` returned `isError: true` (`tool_is_error`), the tool wasn't found (`tool_not_found`), or the server answered with a JSON-RPC error (`server_error`, such as an unknown prompt or a method the server lacks). |
| `6` | `--strict` found an error-severity tool-schema portability problem. |
| `7` | `--verify` found a skill that violates SEP-2640 (conformance, digest, or size mismatch). |
| `8` | `--verify` couldn't check every skill within its read bounds. |
| `9` | `--verify --require-digests` found a skill that advertises no digests. |
| `10` | A `--load` run breached a [threshold](/docs/2026-07-28/tools/inspector/load-testing#thresholds) or its [baseline](/docs/2026-07-28/tools/inspector/load-testing#comparing-against-a-baseline) budget. The summary is printed first, and the envelope `code` names the check, such as `load_p99_exceeded` or `load_regression`. |
| `11` | The server answered HTTP 429 (envelope `code` `rate_limited`). The envelope also carries `method`, plus `retryAfter` (the `Retry-After` header as sent) and `retryAfterMs` when the server sent one that parses. |
| `12` | The destination guard refused a URL (`fetch_refused`): a link-local or cloud-metadata address, a non-http(s) scheme, or a redirect it won't follow. Unlike `4`, a retry repeats it. |
| `13` | `skills/list --verify` had nothing to verify (`skills_empty`): the server returned an empty catalog. Non-zero because "verified" over no skills would be a false pass. |
| `14` | A stdio server never came up (`server_exited`): its command couldn't be spawned, or it exited before answering. Its own stderr, printed above the envelope, is the diagnosis. |
| `15` | `server-card/check` found a failing [hosting check](#checking-how-a-card-is-hosted) (`server_card_check_failed`): an unreachable card, a schema error, or missing CORS headers. The report is printed first. Warnings don't fail the run. |
| `130` | A `--load` run was interrupted by Ctrl+C or SIGTERM (envelope `code` `interrupted`). The summary of what completed is printed first. |

On any non-zero exit the CLI also writes a **single JSON line to stderr**:

```json theme={null}
{
  "error": {
    "code": "auth_required",
    "message": "Unauthorized",
    "status": 401,
    "url": "https://api.example/mcp"
  }
}
```

The envelope carries `code` and `message` always, plus `cause` (the underlying error, such as a DNS failure), `status` (the HTTP status) and `url` when known. Query-string secrets in a URL are redacted. `code` is a stable name for the failure: `usage`, `auth_required`, `oauth_error`, `unreachable`, `fetch_refused`, `server_exited`, `tool_not_found`, `tool_is_error`, `server_error`, `no_app`, `schema_unportable`, `store_unavailable`, `rate_limited`, `server_card_unavailable`, `server_card_check_failed`, or the catch-all `error`, among others.

Some envelopes lift structured fields out of `message` so a script can branch on them: a `server_error` carries the server's `jsonRpcCode` (and `jsonRpcData` when sent), and an `oauth_error` carries the authorization server's `oauthError` and `oauthErrorDescription`.

Because it's one line, a caller can parse it with `2>&1 | tail -1 | jq .error`.

A `tools/call` that returns `isError: true` still prints its payload, but exits `5`, so an `&&` chain doesn't proceed on a failed call.

## Authorization in scripts

By default the CLI runs the same loopback OAuth flow as the TUI: it opens a browser and waits on a localhost callback that a CI job can't complete. Two flags make non-interactive runs predictable:

* `--stored-auth-only`: never start interactive OAuth or step-up, and never auto-open a browser. Use tokens from the shared store if present, otherwise fail immediately with `auth_required`. This is the flag CI wants.
* `--use-stored-auth`: reuse a token that the web Inspector already obtained on this machine, refreshing it first when a refresh token is stored. It looks the token up by URL, so it requires `--server-url`.

Without either, and with no TTY on stdin or stderr, the CLI fails fast with `auth_required` rather than hanging for fifteen minutes on a callback nobody will complete.

Three more flags help when a sign-in misbehaves or a server needs more than a bearer token:

* `--oauth-debug`: print each OAuth step to stderr as it runs (protected-resource and authorization-server metadata, client registration, the authorization URL, and the token request and response), one `[oauth]` line per request and response, so the step that broke is the last one printed. Tokens, codes, PKCE verifiers and client secrets are redacted. A run whose stored token is still valid makes no OAuth requests; add `--relogin` to trace a fresh sign-in.
* `--relogin`: delete this server's stored OAuth state before connecting. It also revokes the grant at the authorization server when one advertises a revocation endpoint; add `--no-revoke` to skip that.
* `--dpop`: sender-constrain the server's tokens with [DPoP](https://datatracker.ietf.org/doc/html/rfc9449) for this run, the only way to turn it on for an ad-hoc `--server-url` (a catalog entry's `oauth.dpop` applies on its own). It is refused with `--use-stored-auth`, which injects a plain bearer token; use `--stored-auth-only --dpop` to present a stored token with proofs instead.

See [Authorization](/docs/2026-07-28/tools/inspector/authorization) for the full flow, the web-to-CLI handoff, and `--print-handoff`.

## Recipes

### Verify a server in CI

```bash theme={null}
set -euo pipefail

# Fail the build if the server can't be reached or doesn't expose the tool
mcp-inspector --cli --config ./ci-servers.json --server my-server \
  --stored-auth-only --method tools/list --format json \
  | jq -e '.result.tools | map(.name) | index("get_weather")' > /dev/null
```

### CI gates

These flags turn a check into a non-zero exit, each with its own code so a job can tell the failures apart:

* `--strict` (with `tools/list`): reports tool-schema portability problems in full on stderr (path, issue, suggested fix) and exits `6` if any is error-severity. Without it, `tools/list` prints only a one-line count. Under `--format json` the findings are folded into the output as `schemaFindings`.
* `--verify` (with `skills/list` or `skills/get`): runs the SEP-2640 conformance, digest and frontmatter checks, writes one JSON report per skill on stdout, and exits `7` on a violation, `8` when the read bounds stopped it before every skill was checked, or `13` when `skills/list` returned no skills to check. `--skill-catalog-max-skills` and `--skill-catalog-max-bytes` set those bounds.
* `--require-digests` (with `--verify`): exits `9` for a skill that advertises no digests, instead of reporting it as unverifiable and exiting `0`.
* `--load-max-error-rate`, `--load-max-p50`, `--load-max-p95`, `--load-max-p99` and `--load-min-throughput` (with `--load`): print the load run's summary, then exit `10` when the run breaches the limit. `--load-baseline` with `--load-max-regression` does the same for a run worse than a saved one. See [Thresholds](/docs/2026-07-28/tools/inspector/load-testing#thresholds) and [Comparing against a baseline](/docs/2026-07-28/tools/inspector/load-testing#comparing-against-a-baseline).

```bash theme={null}
mcp-inspector --cli <server> --method tools/list --strict > /dev/null
mcp-inspector --cli <server> --method skills/list --verify --require-digests
mcp-inspector --cli <server> --method tools/call --tool-name get_weather --load --load-requests 200 --load-max-p99 500
```

### Branch on the failure class

```bash theme={null}
if out=$(mcp-inspector --cli "$URL" --transport http --method tools/list 2>err.json); then
  echo "$out"
else
  case $? in
    3) echo "needs auth: run the web inspector once to sign in" ;;
    4) echo "server unreachable" ;;
    *) jq .error < err.json ;;
  esac
fi
```

### Smoke-test every tool that has a UI

```bash theme={null}
mcp-inspector --cli "$URL" --transport http --method tools/list --app-info \
  | jq -r 'select(.hasApp) | .toolName'
```

### Inspect a catalog without connecting

```bash theme={null}
mcp-inspector --cli --catalog ~/.mcp-inspector/mcp.json --method servers/list
mcp-inspector --cli --catalog ~/.mcp-inspector/mcp.json --method servers/show --server my-server
```

> [!WARNING]
>
> `servers/show` redacts secret-bearing fields (`env` values, sensitive headers,
> OAuth client secrets), but it does **not** scrub credentials embedded in a
> server `url` (userinfo or query tokens) or in stdio `args`. Treat raw URL and
> `detail` fields as sensitive before pasting them into an issue.

### Editing the catalog

`servers/add`, `servers/edit`, and `servers/remove` write the catalog without connecting to anything. They go through the same code as the web client's server list, so `env` values and client secrets land in the [secret store](/docs/2026-07-28/tools/inspector/configuration#where-secrets-are-stored) exactly as they would from the UI, and a running web client picks up the change.

```bash theme={null}
# Add: the positional target or --server-url describes the entry, not a server to connect to
mcp-inspector --cli node build/index.js -e API_KEY=secret --method servers/add --server my-server

# Edit: change the target, -e, --cwd, --header, or --protocol-era, turn on --dpop, or rename it
mcp-inspector --cli --method servers/edit --server my-server --rename my-renamed-server

# Remove the entry and its stored secrets
mcp-inspector --cli --method servers/remove --server my-renamed-server
```

Only the writable catalog (`--catalog`, `MCP_CATALOG_PATH`, or the default) can be written; `--config` is refused. With an in-memory secret store, a write that supplies `-e` values (and a `--rename`) is refused, since the secrets would be lost when the run exits.

## Proxies

Connections to remote HTTP/SSE servers honor the conventional proxy variables: `HTTPS_PROXY` / `HTTP_PROXY` (and their lowercase forms) select the proxy and `NO_PROXY` exempts hosts. No Inspector-specific flag is needed, and the proxy agent is loaded lazily, so runs without a proxy pay nothing. The same applies to the web client's backend.