# Configuration and flags
Source: https://modelcontextprotocol.io/docs/2026-07-28/tools/inspector/configuration

Catalog vs. config files, which client owns which flag, and every environment variable

The `mcp-inspector` binary is a launcher: it reads two flags of its own and forwards every other argument to one of three clients (web, CLI, or TUI). Each client defines its own flags, so a flag that works in one can be unknown to another (`--method`, for example, is CLI-only). This page groups flags and environment variables by the client that owns them.

## The launcher owns exactly two things

| Flag | Behavior |
| - | - |
| `--web` / `--cli` / `--tui` | Selects the client, `--web` by default. Passing more than one fails with `Specify at most one of --web, --cli, or --tui.` Launcher flags must come first: parsing stops at the first argument the launcher does not own, and everything from that point on is forwarded to the client unchanged. |
| `-h` / `--help` | With no mode flag, prints the launcher's own help and exits. With a mode flag it is forwarded, so `mcp-inspector --cli --help` prints the CLI's help. |
| `-V` / `--version` | Listed in the launcher's help, but the launcher does not act on it. The flag is forwarded to the selected client, which prints the Inspector version, so `mcp-inspector -V` prints it through the web client and `mcp-inspector --cli -V` through the CLI. |

Everything below belongs to a client.

> [!NOTE]
>
> The package also installs a second, separate bin, `mcpdo`, the experimental
> [connection client](/docs/2026-07-28/tools/inspector/mcpdo). It is not reached
> through the launcher and takes no mode flag.

## Choosing servers

### `--catalog` vs. `--config`

The CLI and TUI resolve `--catalog` and `--config` through the same shared code, and the web client applies the same rules, so each flag means the same thing in all three. Where the two differ from each other is the table below.

| | `--catalog <path>` | `--config <path>` |
| - | - | - |
| **Writable?** | Yes, the Inspector's own server list. | No. Served as-is, never written, seeded, or migrated. |
| **Missing file?** | Created and seeded (see below). | **Errors.** |
| **Default** | `~/.mcp-inspector/mcp.json`, or the `MCP_CATALOG_PATH` environment variable. | None; you must pass it. |
| **Editable in the web UI?** | Yes. | No. |
| **Use it for** | Your own working set of servers. | A read-only session against someone else's config file. |

The two are **mutually exclusive**, and neither combines with an ad-hoc target. Passing both is rejected identically by all three clients. The web client is stricter in one respect: it also rejects `--header` and `--protocol-era` alongside a file, where the CLI and TUI apply them on top of the file's settings.

> [!NOTE]
>
> **What a freshly seeded catalog contains depends on the client.** The web backend seeds three sample servers, so a first launch has something to connect to immediately:
>
> ```json theme={null}
> {
>   "mcpServers": {
>     "filesystem-server-default": {
>       "type": "stdio",
>       "command": "npx",
>       "args": ["-y", "@modelcontextprotocol/server-filesystem", "/tmp"]
>     },
>     "everything-server-default": {
>       "type": "stdio",
>       "command": "npx",
>       "args": ["-y", "@modelcontextprotocol/server-everything"]
>     },
>     "example-server-default": {
>       "type": "streamable-http",
>       "url": "https://example-server.modelcontextprotocol.io/mcp"
>     }
>   }
> }
> ```
>
> The CLI and TUI seed an empty `{ "mcpServers": {} }` instead: they are non-interactive or list-driven, so sample entries would be noise rather than a starting point.
>
> Either way, seeding happens only when the file does not exist yet, and a read-only `--config` is never seeded at all.

> [!NOTE]
>
> `--config` is what you want when pointing the Inspector at a config file you
> didn't write: a coworker's, a client application's, or one checked into a
> repo. It guarantees the Inspector will not touch the file.

### Ad-hoc targets

Instead of a file you can name one server directly, either as a positional command (stdio) or a URL:

```bash theme={null}
mcp-inspector node build/index.js                              # stdio, positional
mcp-inspector --server-url https://api.example.com/mcp --transport http
```

### Shared server-selection flags

Defined **separately by each of web, CLI, and TUI**, so they're available in all three, with the divergences noted:

| Flag | Meaning | Divergence |
| - | - | - |
| `--catalog <path>` | Writable catalog file. | None |
| `--config <path>` | Read-only session file. | None |
| `--server <name>` | Pick one named server out of the file. | **Selects only in the CLI.** The web client accepts it but ignores it with a note, listing every server. The TUI doesn't define it (an unknown-option error) and lets you choose interactively. |
| `--transport <type>` | `stdio`, `sse`, or `http`. | Ad-hoc targets only. |
| `--server-url <url>` | Server URL for SSE/HTTP. | Ad-hoc targets only. |
| `--cwd <path>` | Working directory for a stdio server process. | None |
| `-e <KEY=VALUE>` | Environment variables for a stdio server. Repeatable. | None |
| `--header "Name: Value"` | HTTP headers for an HTTP/SSE server. Repeatable. | Requires an ad-hoc HTTP/SSE server on the web client. |
| `--protocol-era <era>` | `legacy`, `auto`, or `modern`: the [protocol era](/docs/2026-07-28/tools/inspector/protocol-eras) to negotiate. | Requires an ad-hoc target on the web client. The CLI and TUI also let it override a file's `protocolEra`. |
| `--skill-catalog-max-skills <n>` / `--skill-catalog-max-bytes <n>` | Budget for a skills verification run (most skills, most bytes read). | **CLI and TUI only.** Overrides the file's `skillCatalogMaxSkills` / `skillCatalogMaxBytes`. |
| `[target...]` | Positional command/URL for one ad-hoc server. | None |

### The `--` separator

The **web and TUI** clients pass everything after a bare `--` to the target command as its own arguments. This is how you pass a flag that the Inspector would otherwise eat:

```bash theme={null}
mcp-inspector node build/index.js -- --config /etc/myserver.conf --verbose
```

Without the separator, `--config` would be read as the Inspector's own read-only-session flag.

**The CLI splits the other way:** everything *before* `--` is the target, and everything after it is the Inspector's own options. Without a `--`, the CLI's target is only the leading run of arguments that don't start with a dash, so a server that takes flags needs the separator:

```bash theme={null}
mcp-inspector --cli node build/index.js --config /etc/myserver.conf --verbose -- --method tools/list
```

## Web-only flags

| Flag | Meaning |
| - | - |
| `--dev` | Run the Vite dev server instead of the pre-built bundle. Useful when working on the Inspector itself. |
| `--webhook-public-address <url>` | Public base URL MCP servers reach the [Events](/docs/2026-07-28/tools/inspector/web) webhook receiver at, usually a tunnel you run. `/webhooks/events` is appended unless the value already ends in it. Wins over `MCP_WEBHOOK_PUBLIC_ADDRESS`. |

## CLI and TUI: OAuth client flags

These five are defined by the **CLI and TUI** only. The web client obtains the same settings through its Client Settings dialog.

| Flag | Environment variable | Meaning |
| - | - | - |
| `--client-config <path>` | `MCP_CLIENT_CONFIG_PATH` | Install-level client config. Default `~/.mcp-inspector/storage/client.json`. |
| `--client-id <id>` | None | OAuth client ID for a static client. Overrides `client.json`. |
| `--client-secret <secret>` | None | OAuth client secret for confidential clients. Overrides `client.json`. |
| `--client-metadata-url <url>` | None | CIMD metadata URL. Overrides `client.json`. |
| `--callback-url <url>` | `MCP_OAUTH_CALLBACK_URL` | The redirect URI sent to the authorization server. Default `http://127.0.0.1:6276/oauth/callback`. Must be a loopback host (`localhost`, `127.0.0.1` or any other `127.x.x.x` address, or `[::1]`): the local callback listener receives the authorization code over plaintext `http`, so any other host is rejected and there is no flag to override this. |

## CLI-only flags

The whole scripting surface belongs to the CLI. See [CLI client](/docs/2026-07-28/tools/inspector/cli) for usage.

| Group | Flags |
| - | - |
| **What to invoke** | `--method`, `--tool-name`, `--tool-arg`, `--tool-args-json`, `--uri`, `--cursor`, `--prompt-name`, `--prompt-args`, `--event-name`, `--event-arg`, `--log-level`, `--metadata`, `--tool-metadata`, `--rename` |
| **How to run it** | `--connect-timeout`, `--format`, `-q` / `--quiet`, `--output`, `--output-format`, `--app-info`, `--advertise-apps`, `--strict`, `--verify`, `--require-digests`, `--completion <shell>` (`bash`, `zsh`, or `fish`) |
| **Load test** | `--load` and the `--load-*` flags that shape and judge a run, such as `--load-concurrency`, `--load-duration`, `--load-rate`, `--load-scenario` and `--load-max-p99` (see [Load testing](/docs/2026-07-28/tools/inspector/load-testing)) |
| **Auth** | `--use-stored-auth`, `--stored-auth-only`, `--relogin`, `--no-revoke`, `--wait-for-auth`, `--list-stored-auth`, `--print-handoff`, `--dpop`, `--oauth-debug` (see [Authorization](/docs/2026-07-28/tools/inspector/authorization)) |
| **Server Card** | `--server-card <url>`, `--card-var <key>=<value>` (see [Connecting from a card](/docs/2026-07-28/tools/inspector/cli#connecting-from-a-card)) |

## Environment variables

Environment variables split the same way as flags: two are read by the launcher itself, and the rest belong to the CLI and TUI, to the web backend, or to every client (the secret store).

### Read by the launcher

| Variable | Effect |
| - | - |
| `MCP_DEBUG` | Append the error stack to a top-level `--web` or `--tui` failure (a `--cli` failure always prints its [JSON error envelope](/docs/2026-07-28/tools/inspector/cli#exit-codes-and-error-envelopes) instead). Only when set to a meaningful value: `0`, `false`, and empty read as off. |
| `DEBUG` | Same, with the same meaningful-value rule, so a stray `DEBUG=0` doesn't turn stack traces on and `DEBUG` still works as the npm `debug` package's namespace filter. |

The TUI reads both variables itself, with the same rule, for its own top-level failure.

### CLI and TUI

Some of these are read by the web backend or by `mcpdo` too, as the **Read by** column shows.

| Variable | Read by | Effect |
| - | - | - |
| `MCP_CATALOG_PATH` | Web, CLI, TUI, mcpdo | Fallback for `--catalog`. Every client ignores it when `--config` is given. The CLI honors it only when no ad-hoc target is given, so a shell that exports it can still run one-off ad-hoc invocations. The web client and TUI apply it regardless, so combining it with an ad-hoc target is rejected there. |
| `MCP_CLIENT_CONFIG_PATH` | CLI, TUI, mcpdo | Fallback for `--client-config`. |
| `MCP_OAUTH_CALLBACK_URL` | CLI, TUI, mcpdo | Fallback for `--callback-url`. |
| `MCP_STORAGE_DIR` | Web, CLI, TUI, mcpdo | Storage directory. Relocates the OAuth state file (`<dir>/oauth.json`) and the secrets file (`<dir>/secrets.json`). |
| `MCP_INSPECTOR_OAUTH_STATE_PATH` | CLI, TUI, mcpdo | Per-file override of the OAuth state path. Takes precedence over `MCP_STORAGE_DIR`. |
| `MCP_AUTO_OPEN_ENABLED` | Web, CLI, mcpdo | Controls browser auto-open. `false` never opens one. In the CLI, `true` forces auto-open and lets interactive OAuth run without a TTY, and unset opens only on a TTY. In the web client, unset opens the UI at launch. The TUI does not read it. |
| `MCP_INSPECTOR_LOG_DIR` | TUI | Directory of the TUI's `auth.log`. Defaults to `~/.mcp-inspector`. |
| `LOG_LEVEL` | TUI | Level of that log, as a pino level name. Defaults to `info`. |
| `NO_COLOR` | CLI, mcpdo | Any non-empty value disables ANSI styling in human-readable output: all of mcpdo's `--format text` output (the same as `--plain`), and the sign-in prompt the CLI writes to stderr. |

### Web backend environment variables

| Variable | Effect |
| - | - |
| `MCP_INSPECTOR_API_TOKEN` | Pin the [session token](/docs/2026-07-28/tools/inspector/web#the-session-token) instead of generating a random one per launch. |
| `DANGEROUSLY_OMIT_AUTH` | Disable the `/api/*` token check entirely. Only `true` or `1` turn it off. |
| `HOST` | Bind host. Defaults to `127.0.0.1`. |
| `CLIENT_PORT` | Web UI port. Defaults to `6274`. |
| `DANGEROUSLY_BIND_ALL_INTERFACES` | Required opt-in to bind a wildcard host (`0.0.0.0`, `::`, or any equivalent spelling). |
| `ALLOWED_ORIGINS` | Comma-separated origin allow-list. **Replaces** the default list rather than merging. |
| `MCP_INSPECTOR_ALLOWED_HOSTS` | Comma-separated extra hostnames accepted in the `Host` header, for a reverse proxy that rewrites `Host`. `localhost` and `*.localhost`, IPv4 and bracketed IPv6 literals, the bind host (unless it is a wildcard), and the hostname of every `ALLOWED_ORIGINS` entry are always accepted. An entry starting with `.` (`.example.com`) admits that domain and its subdomains. An entry with a scheme, port, path, wildcard, or whitespace is dropped with a warning. The port is not compared. Any other `Host` gets a `403`. |
| `MCP_PROXY_AUTH_TOKEN` | Deprecated v1 name for `MCP_INSPECTOR_API_TOKEN`, used only when the new name is unset. |
| `MCP_SANDBOX_PORT` | MCP Apps sandbox port. Defaults to `6275`; `0` asks the OS for a free port. |
| `SERVER_PORT` | v1's proxy port, now only a fallback for the sandbox port when `MCP_SANDBOX_PORT` is unset or invalid. |
| `MCP_APP_ORIGIN_PORT` | Port of the app-origin server used by MCP Apps that declare `_meta.ui.domain`. Defaults to `6278`; `0` asks the OS. |
| `MCP_SANDBOX_FULL_ADDRESS` | Public URL of the MCP Apps sandbox proxy, for running behind a reverse proxy. |
| `MCP_APP_ORIGIN_FULL_ADDRESS` | Public origin that `_meta.ui.domain` app documents are served from, for running behind a reverse proxy. |
| `MCP_WEBHOOK_PUBLIC_ADDRESS` | Public base URL of the Events webhook receiver, which is a `POST /webhooks/events` route on the UI listener. Defaults to `http://<bind host>:<CLIENT_PORT>/webhooks/events`, which a remote server usually cannot reach, so point it at a tunnel or reverse proxy you run. `/webhooks/events` is appended unless the value already ends in it. A value that is not an absolute `http(s)` URL, or carries credentials, a query string or a fragment, is ignored with a warning. `--webhook-public-address` wins over it, and **Client Settings → Webhook receiver** can change it for the life of the process. |
| `MCP_LOG_FILE` | Append the backend's structured (JSON lines) log to this file. |
| `INSPECTOR_TLS_KEY_PATH` | PEM private key for the web UI listener. Set together with `INSPECTOR_TLS_CERT_PATH` to serve the UI over `https`. Setting one without the other, an unreadable file, or a key and certificate that are not a usable pair is a startup error. The listener does not fall back to `http`. A blank value counts as unset. Only the UI listener is covered. The sandbox and app-origin listeners stay `http`. The CLI's `--print-handoff` emits an `https://` deep link when both are set. |
| `INSPECTOR_TLS_CERT_PATH` | PEM certificate (or chain) for the key in `INSPECTOR_TLS_KEY_PATH`. |
| `MCP_AUTO_OPEN_ENABLED` | `false` stops the browser from opening at launch. See [CLI and TUI](#cli-and-tui). |
| `MCP_CATALOG_PATH`, `MCP_STORAGE_DIR` | As described under [CLI and TUI](#cli-and-tui). |
| `HTTPS_PROXY` / `HTTP_PROXY` / `NO_PROXY` | Standard proxy routing for outbound MCP connections. |

> [!WARNING]
>
> Never combine `DANGEROUSLY_OMIT_AUTH` and `DANGEROUSLY_BIND_ALL_INTERFACES`.
> The web backend spawns processes and holds OAuth tokens, so anyone who can
> reach it can drive it.

What the token does and does not protect is laid out under [The web backend and its API token](/docs/2026-07-28/tools/inspector/security#the-web-backend-and-its-api-token).

### Node.js variables

These belong to Node, not the Inspector, but they solve a common connection problem: a server with a self-signed or privately issued certificate (`https://localhost`, say) fails to connect with a generic fetch error. Every client connects from Node, the web client included (from its backend, not the browser), so trusting the certificate in your browser does not help.

| Variable | Effect |
| - | - |
| `NODE_EXTRA_CA_CERTS` | PEM file of extra CA certificates (or the self-signed certificate itself) to trust in addition to Node's bundled ones. Read once at startup. **Prefer this.** |
| `NODE_TLS_REJECT_UNAUTHORIZED` | `0` disables certificate verification for **every** TLS connection the process makes, OAuth servers included. Local development only. |

### Secret store variables

Read by **every** client: web, CLI, TUI, and [mcpdo](/docs/2026-07-28/tools/inspector/mcpdo). How they combine is described under [Where secrets are stored](#where-secrets-are-stored).

| Variable | Effect |
| - | - |
| `MCP_INSPECTOR_SECRET_STORE` | `keyring`, `file`, or `memory` (case-insensitive) picks the store outright and skips the keychain probe. Empty counts as unset; any other value is ignored with a warning. |
| `MCP_INSPECTOR_SECRET_FILE` | Path of the file store. Defaults to `secrets.json` in `MCP_STORAGE_DIR` when that is set, else `~/.mcp-inspector/secrets.json`. |
| `MCP_INSPECTOR_SECRET_KEY_FILE` | Path of a file holding the passphrase that encrypts the file store (trailing line breaks removed). **Preferred**, and what Docker and Compose secrets are for. If the file is missing, unreadable or empty, the store refuses to read or write. |
| `MCP_INSPECTOR_SECRET_KEY` | The passphrase itself. Use a generated, high-entropy value. Setting both key variables (with a non-blank `MCP_INSPECTOR_SECRET_KEY`) is an error. |
| `MCP_INSPECTOR_PERSIST_TOKENS` | Which acquired OAuth tokens are persisted: `all` (default), `access` (no refresh tokens), or `none` (re-authorize every run). Client secrets are always persisted. |

## Where secrets are stored

The Inspector keeps credentials out of `mcp.json`, `client.json` and `oauth.json`, so that sharing, committing or syncing those files does not leak them. These are stored in a **secret store** instead:

* acquired OAuth tokens (access, refresh and IdP session tokens);
* each server's OAuth client secret, and the enterprise IdP client secret from Client Settings;
* each stdio server's `env:` values. When an entry is saved, each `env` key stays in `mcp.json` with an empty value and the real value goes to the store.

**`headers` are not moved.** They are saved in `mcp.json` exactly as written, so a header that carries a credential stays in the file.

### How the store is chosen

Each process picks one store, once, the first time it needs it: the web backend at startup, the CLI and TUI on first use. All clients use the same order:

1. **`MCP_INSPECTOR_SECRET_STORE`**, if set to `keyring`, `file` or `memory`. Nothing is probed.
2. **The OS keychain**, if a probe reaches it: Keychain on macOS, Credential Manager on Windows, the Secret Service (libsecret, such as GNOME Keyring or KWallet) on Linux. Entries go under the service name `mcp-inspector`. Most desktop installs stop here.
3. **A fallback**, announced on stderr:
   * `memory` in a container whose secrets directory is **not** on a mounted volume, because a file in the container's writable layer would be lost anyway;
   * `file` everywhere else.

| Where you run it | Store | Survives a restart? |
| - | - | - |
| Desktop macOS or Windows, or Linux with a Secret Service running | OS keychain | Yes |
| Linux without libsecret or a Secret Service | File (`secrets.json`, mode `0600`) | Yes |
| Headless server or SSH session with no D-Bus session | File | Yes |
| Android/Termux | File | Yes |
| Container with **no volume** on the secrets directory | Memory | No, this session only |
| Container **with** a volume on the secrets directory | File | Yes |

> [!WARNING]
>
> **With no keychain, secrets go to a plaintext file, and you did not have to ask for it.** On a host where the keychain probe fails (Linux without libsecret or a running Secret Service, a headless server or SSH session with no D-Bus session, Android/Termux), the Inspector **automatically** stores secrets in `~/.mcp-inspector/secrets.json`. Unless you supply a key, that file is **unencrypted**. Mode `0600` keeps out other non-root users, but not root, not backups or copies of your home directory, and not any program running as you, including the stdio servers the Inspector starts.
>
> Pick one:
>
> * **Get a keychain back:** install libsecret and run a Secret Service (for example `gnome-keyring`), or run the Inspector inside a desktop session. On the next start the Inspector moves the file's secrets into the keychain and deletes the file.
> * **Encrypt the file:** supply a generated key with `MCP_INSPECTOR_SECRET_KEY_FILE` (preferred) or `MCP_INSPECTOR_SECRET_KEY`.
> * **Don't write secrets to disk at all:** `MCP_INSPECTOR_SECRET_STORE=memory`, and re-enter them each session.
>
> Even encrypted, secrets on disk carry moderate risk. See [what the file store protects against](/docs/2026-07-28/tools/inspector/security#what-the-file-store-protects-against).

[mcpdo](/docs/2026-07-28/tools/inspector/mcpdo) never falls back to `memory`: its commands and its daemon are separate processes, so it uses the file store instead.

### The file store

The file lives at `MCP_INSPECTOR_SECRET_FILE` if set, else `secrets.json` inside `MCP_STORAGE_DIR` if that is set, else `~/.mcp-inspector/secrets.json`. The default sits **beside** the storage directory (`~/.mcp-inspector/storage`), not inside it.

* **Encryption is opt-in.** With a key, the file is encrypted with AES-256-GCM, the passphrase stretched by scrypt against a random salt regenerated on every write. Generate the key rather than choosing it, for example `(umask 077 && openssl rand -base64 32 > ~/.config/mcp-inspector/secret-key)`, and keep it away from the secrets file, its backups and any repository.
* **Adding a key later is safe.** The next write upgrades a plaintext file in place.
* **Changing or losing the key is not.** A file that no longer decrypts reads as empty, and the Inspector refuses to overwrite it. Restore the key, or delete the file and enter the values again.
* **Permissions are enforced.** The file is written `0600` and re-tightened at startup. If it can't be (another owner, a read-only mount), the log and the settings footer say so.
* **Concurrent Inspectors are safe.** A CLI run next to a web session serializes on a lock beside the file and verifies each write by reading it back.

### Where the active store is reported

* **On stderr**, when the store is selected: a warning on any keychain fallback, and another if the file is unencrypted, loosely permissioned or unreadable. Both end with a link to the Inspector's [secret storage guide](https://github.com/modelcontextprotocol/inspector/blob/main/docs/secret-storage.md). The web client's startup banner has a `Secrets:` line on every run.
* **In the web client**, a footer in the **Client Settings**, **Server Settings** and **Add / Edit / Clone server** dialogs names the store, and turns into a warning when it is memory-only, unencrypted, loosely permissioned or unreadable.

### Moving back to a keychain

Install libsecret (or start a Secret Service) on a machine that was using the file store, and the next start selects the keychain and **moves the file's contents into it**. A value already in the keychain wins over the file's. The file is deleted only once every entry is accounted for, and a file that can't be decrypted is left in place. Setting `MCP_INSPECTOR_SECRET_STORE=keyring` triggers the same hand-off. Choosing `file` or `memory` never copies anything out of the keychain.

## Catalog file format

A catalog or config file is the familiar MCP client config shape (a `mcpServers` object) with per-server Inspector settings alongside:

```json theme={null}
{
  "mcpServers": {
    "my-stdio-server": {
      "command": "node",
      "args": ["build/index.js"],
      "env": { "API_KEY": "..." }
    },
    "my-modern-server": {
      "type": "http",
      "url": "https://api.example.com/mcp",
      "protocolEra": "modern",
      "modernLogLevel": "info",
      "headers": { "X-Tenant": "acme" },
      "roots": [{ "uri": "file:///Users/me/project", "name": "project" }]
    }
  }
}
```

Fields that equal their default are omitted when the Inspector writes the file back, keeping diffs minimal. `protocolEra` (see [Protocol eras](/docs/2026-07-28/tools/inspector/protocol-eras)) defaults to `legacy` and `modernLogLevel` to `debug`. `"type": "http"` is accepted as an alias of `"streamable-http"` and written back in the long form.

The Inspector-specific fields and their defaults:

| Field | Default | Meaning |
| - | - | - |
| `headers` | | HTTP headers for an SSE or Streamable HTTP server, as a flat object. |
| `metadata` | | Default `_meta` object merged into every outgoing request. Values may be any JSON. |
| `protocolEra` | `legacy` | `legacy`, `auto`, or `modern`. See [Protocol eras](/docs/2026-07-28/tools/inspector/protocol-eras). |
| `elicitCapability` | `both` | Elicitation capability advertised to the server: `off`, `url`, `form`, or `both`. Read by `mcpdo` only. |
| `modernLogLevel` | `debug` | Per-request log level stamped on modern connections, or `off`. Legacy connections ignore it. |
| `connectionTimeout` | `30000` | Connect-time timeout in ms. `0` disables it. Values above `2147483647` (the longest a timer can wait) are clamped to it. |
| `requestTimeout` | | Per-request timeout in ms. |
| `taskTtl` | `60000` | TTL in ms for tasks created with **Run as task**. |
| `autoRefreshOnListChanged` | `false` | Refresh the tools, resources, and prompts lists on `list_changed` instead of only flagging the indicator. |
| `paginatedLists` | `false` | Fetch the lists one page at a time instead of aggregating every page on load. Web only: the TUI always loads every list in full. |
| `suppressNotificationStream` | `false` | Legacy-era Streamable HTTP only: do not open the standalone `GET` notification stream. |
| `cookieJar` | `false` | Streamable HTTP and SSE: keep an in-memory cookie jar for the connection, for a server behind a load balancer that routes by cookie affinity. Cookies last one connection, are never written to disk, and are never sent to another origin. |
| `serverCard` | | An imported server's [Server Card](/docs/2026-07-28/tools/inspector/web#server-cards) source: `{ "kind": "url", "cardUrl" }`, or `{ "kind": "inline", "catalogUrl", "identifier" }` for a card inline in a catalog. The card isn't stored. |
| `advertisedExtensions` | | Per-extension overrides of which extensions the Inspector advertises, keyed by extension id. |
| `maxFetchRequests` | `1000` | HTTP requests kept in the Network log for this server. `0` means unlimited. |
| `skillCatalogMaxSkills` | `256` | Most skills read in one skills verification run. A positive integer. |
| `skillCatalogMaxBytes` | `67108864` | Most bytes read across all skills in one skills verification run (64 MiB). A positive integer. |
| `roots` | | Roots advertised through the `roots` capability, each `{ "uri", "name" }`. |
| `oauth.clientId` | | OAuth client ID for a static client. |
| `oauth.clientSecret` | | OAuth client secret for a confidential client. Kept in the secret store, not in the file. |
| `oauth.clientPrivateKey` | | Enterprise-managed only: a PKCS#8 PEM or private JWK used for `private_key_jwt` client authentication at the resource authorization server. Kept in the secret store. |
| `oauth.expectedIssuer` | | Enterprise-managed only: pins the resource authorization server the client credentials belong to. |
| `oauth.scopes` | | Scopes to request, as one string. |
| `oauth.enterpriseManaged` | | `true` connects through the enterprise IdP (EMA) instead of standard OAuth. |
| `oauth.onInsufficientScope` | `reauthorize` | Step-up policy for `403 insufficient_scope`: `reauthorize` or `throw`. |
| `oauth.dpop` | `false` | Request [DPoP](/docs/2026-07-28/tools/inspector/authorization#dpop-sender-constrained-tokens)-bound tokens. Only `true` is written. |
| `oauth.skipIssuerMetadataValidation` | `false` | Accept authorization-server metadata whose `issuer` does not match its URL. Weakens a security check; see [Issuer checks](/docs/2026-07-28/tools/inspector/authorization#issuer-checks). Only `true` is written. |
| `oauth.requestRefreshToken` | `true` | Whether the client declares the `refresh_token` grant when it registers. Only `false` is written. |
| `oauth.scopeOnRefresh` | `false` | Whether a refresh-token request carries `scope`. Only `true` is written. |
| `oauth.revokeOnClear` | `true` | Whether clearing this server's OAuth state also revokes the grant at the authorization server (RFC 7009). Only `false` is written. |
| `oauth.authorizationParams` | | Extra query parameters for the authorization request. Reserved keys are dropped with a warning. |
| `oauth.authorizationUrl` | | Overrides the `authorization_endpoint` the authorization server's metadata advertises. |
| `oauth.tokenUrl` | | Overrides the `token_endpoint` the authorization server's metadata advertises. |

You do not have to hand-write these; the web client can [import an existing client config](/docs/2026-07-28/tools/inspector/recipes#importing-an-existing-client-config) from Claude Desktop, Cursor, Cline, or VS Code, or a registry `server.json`, or [import a server from its Server Card](/docs/2026-07-28/tools/inspector/web#importing-from-a-card).