# Load testing
Source: https://modelcontextprotocol.io/docs/2026-07-28/tools/inspector/load-testing

Call a tool, or a weighted mix of tools, resources and prompts, repeatedly and concurrently from the web client, the CLI or mcpdo, and read the latency and error-rate summary

The Inspector can aim one of its own connections at a server and keep calling it, so you can see how the server behaves under concurrent or sustained traffic without rebuilding the connection's transport, headers and OAuth in a separate script. When the run ends, you get one latency and error-rate summary.

One engine runs behind three front ends, so the settings, their defaults and the summary fields mean the same thing in each:

| Client | How to start a run |
| - | - |
| [Web](/docs/2026-07-28/tools/inspector/web) | The **Load test** button on a tool, on the Tools screen. |
| [CLI](/docs/2026-07-28/tools/inspector/cli) | `--method tools/call --load`, which connects, runs and disconnects. |
| [mcpdo](/docs/2026-07-28/tools/inspector/mcpdo) | `tools/call --load` against an open connection, run inside the daemon. |

## In the web client

Select a tool on the Tools screen and choose **Load test**, beside **Execute Tool**. Each call sends the arguments currently in the tool's form, so fill those in first. Placeholders such as `{{seq}}` in a value are filled in per call (see [Varying the arguments](#varying-the-arguments)).

![](https://mintcdn.com/mcp/wLu3KAa2YGoA7yJe/images/inspector/load-test-button.png?fit=max\&auto=format\&n=wLu3KAa2YGoA7yJe\&q=85\&s=f5a43de3b4e2fe091e6c5a0491929731)

The Load test button beside Execute Tool. This form's message, load \{\{seq}}, gives each call a distinct value.

The panel loads either the selected tool or a pasted [scenario](#scenarios). Set the concurrency, the rate (empty for as fast as possible), the duration or request count, and a warm-up, or give comma-separated **Steps** to run [stepped load](#stepped-and-ramped-load) by concurrency or by rate. Then choose **Start**.

![](https://mintcdn.com/mcp/wLu3KAa2YGoA7yJe/images/inspector/load-test-form.png?fit=max\&auto=format\&n=wLu3KAa2YGoA7yJe\&q=85\&s=bd6b4d040987eec16588bdd6cb95e771)

The form, set for 10 calls in flight at 40 calls per second for 6 seconds, after a 1-second warm-up.

While the run goes, a progress line shows the calls so far and the latest p50 and p99. **Stop** ends the run early.

![](https://mintcdn.com/mcp/wLu3KAa2YGoA7yJe/images/inspector/load-test-running.png?fit=max\&auto=format\&n=wLu3KAa2YGoA7yJe\&q=85\&s=f078cfcc490ade4db845207d3bcdaf3a)

A run in progress.

When the run ends, the summary renders as tables: an overview of counts and rates, the latency percentiles of the successful and failed calls, and the warm-up, steps, stages and error messages when the run has them. The fields are the same ones the command line reports, described in [The summary](#the-summary).

![](https://mintcdn.com/mcp/wLu3KAa2YGoA7yJe/images/inspector/load-test-summary.png?fit=max\&auto=format\&n=wLu3KAa2YGoA7yJe\&q=85\&s=1493229de8e0ae2ae06e87726f18bc33)

The summary of that run: every call succeeded, and the target rate of 40 calls per second was met with no dropped slots.

![](https://mintcdn.com/mcp/wLu3KAa2YGoA7yJe/images/inspector/load-test-scenario-stages.png?fit=max\&auto=format\&n=wLu3KAa2YGoA7yJe\&q=85\&s=2e7be20ec8319f423ef95c3b4fbd53ce)

A two-step scenario stepped over concurrency 2, 4 and 8. The get_temp step omits a required argument, so it fails every call, which shows the per-step rows, the per-stage rows and the error tally.

The run happens in the browser rather than on the backend, because the connection being inspected, with its transport, OAuth tokens, headers and negotiated era, lives in the tab. Every call therefore crosses the browser-to-backend hop, and the page records each call in the monitoring sidebar, so latencies include both. Close the sidebar for figures that measure the server rather than the page.

## From the command line

The same runs, from the CLI and from mcpdo:

```bash theme={null}
# 20 calls in flight for 30 seconds
mcp-inspector --cli <server> --method tools/call --tool-name search \
  --tool-arg query=mcp --load --load-concurrency 20 --load-duration 30

# exactly 500 calls, started at no more than 50 per second
mcp-inspector --cli <server> --method tools/call --tool-name search \
  --tool-arg query=mcp --load --load-requests 500 --load-rate 50

# the first run again, on an open mcpdo connection
mcpdo @my-server tools/call search query:=mcp --load --load-concurrency 20 --load-duration 30
```

| Flag | Meaning |
| - | - |
| `--load` | Load-test the tool instead of calling it once. Requires `--method tools/call` and `--tool-name <name>` (or a [scenario](#scenarios)). |
| `--load-concurrency <n>` | The most calls in flight at once (default `10`). |
| `--load-duration <sec>` | Stop *starting* calls after this many seconds. Calls already in flight still finish. Default `10` when `--load-requests` is not set. |
| `--load-requests <n>` | Stop after starting this many calls. With `--load-duration` too, whichever is reached first ends the run. |
| `--load-rate <n>` | Start at most this many calls per second across all workers, spaced evenly (default unlimited). |
| `--load-progress <sec>` | How often to print a progress line on stderr (default `5`). See [Watching a run](#watching-a-run). |
| `--load-interval <sec>` | Also report the run as a time series of buckets this long. |
| `--load-warmup <sec>` | Run this long first, at the same concurrency and rate, and leave those calls out of every figure. |

The other `--load-*` flags shape the traffic or judge the result, and each group is covered below:

| Topic | Flags |
| - | - |
| [Varying the arguments](#varying-the-arguments) | `--load-args-file`, `--load-args-random`, and placeholders in argument values |
| [Scenarios](#scenarios) | `--load-scenario` |
| [Stepped and ramped load](#stepped-and-ramped-load) | `--load-steps`, `--load-ramp`, `--load-step-by`, `--load-step-duration`, `--load-stop-on-breach` |
| [Open loop](#open-loop) | `--load-open-loop` |
| [Saving every call](#saving-every-call) | `--output` (CLI only) |
| [Thresholds](#thresholds) | `--load-max-error-rate`, `--load-max-p50`, `--load-max-p95`, `--load-max-p99`, `--load-min-throughput` |
| [Comparing against a baseline](#comparing-against-a-baseline) | `--load-baseline`, `--load-max-regression` |
| [Multiple sessions](#multiple-sessions) | `--load-connections` |
| [Session churn](#session-churn) | `--load-churn`, `--load-churn-calls` |
| [Notification fan-out](#notification-fan-out) | `--load-subscribe`, `--load-subscribers`, `--load-subscribe-wait` |
| [Multiple generator processes](#multiple-generator-processes) | `--load-workers` (CLI only) |

Each `--load-*` flag requires `--load`. In the CLI, `--load` is rejected with any method other than `tools/call`, and with `--app-info`, `--output-format`, `--list-stored-auth` and `--print-handoff`. Each of those mistakes, and each pair of `--load-*` flags that cannot be combined, exits `1` with the envelope `code` `load_flag_conflict`.

## The summary

The [web client](#in-the-web-client) shows the summary as tables. On the command line it goes to stdout in one of three shapes:

* **`--format text`, or no `--format` when stdout is a terminal:** a short, readable table, in colour unless `NO_COLOR` is set. mcpdo prints the same one.
* **`--format json`:** the summary wrapped in `{ "result": … }`.
* **No `--format` when stdout is a pipe or a file:** the bare summary as pretty-printed JSON, so scripts written against earlier releases keep working. Pass `--format json` to be explicit.

The JSON summary looks like this:

```json theme={null}
{
  "tool": "search",
  "concurrency": 20,
  "durationMs": 30000,
  "requests": 41210,
  "ok": 41187,
  "toolErrors": 0,
  "errors": 23,
  "errorRate": 0.0006,
  "elapsedMs": 30012.4,
  "throughput": 1373.12,
  "okThroughput": 1372.35,
  "latencyMs": {
    "min": 2.1,
    "mean": 14.5,
    "p50": 12.9,
    "p90": 22.4,
    "p95": 30.7,
    "p99": 61.3,
    "p999": 140.2,
    "max": 212.8
  },
  "errorLatencyMs": {
    "min": 30001.2,
    "mean": 30003.1,
    "p50": 30002.9,
    "p90": 30004.1,
    "p95": 30004.6,
    "p99": 30004.8,
    "p999": 30004.8,
    "max": 30004.8
  },
  "errorMessages": [{ "message": "Request timed out", "count": 23 }],
  "toolErrorMessages": []
}
```

* **`toolErrors`** counts results that carry `isError: true`, meaning the tool ran and reported a failure. **`errors`** counts calls that never produced a result, such as protocol errors, request timeouts or a dropped connection. `errorRate` is both together over `requests`, rounded to four places.
* **`errorMessages`** groups the thrown messages by frequency. It keeps the first ten distinct messages and counts any others under `(other)`. **`toolErrorMessages`** does the same for `isError` results, using the first text block of each, cut to 200 characters, so a run where every call returned `rate limited` says so.
* **Latency** is measured per call on the client, in milliseconds. `latencyMs` covers the successful calls only, and `errorLatencyMs` covers the failed ones, so failures that return instantly can't make a struggling server look fast. Either is `null` when it has no calls. `throughput` counts every completed call per second, and `okThroughput` counts only the successful ones.
* **Percentiles** are `p50`, `p90`, `p95`, `p99` and `p999` (the 99.9th), by nearest rank. Memory stays bounded however long the run: the first 10,000 latencies of each kind are kept exactly, so a short run's percentiles are exact, and later ones fold into a histogram whose percentiles are within 1% of the exact value. `min`, `max` and `mean` are always exact.
* **`plannedStarts`, `droppedSlots` and `achievedRate`** appear only with `--load-rate`. Starts follow an even `1/rate` grid. A slot missed because every worker was busy is dropped rather than made up later, so a stall is never followed by a burst. A server too slow for the target rate can then report healthy latency while most of the planned load never ran, so when fewer than 90% of `plannedStarts` were started, a warning goes to stderr (dropped by `--quiet`). Raise `--load-concurrency`, lower the rate, or switch to [open loop](#open-loop). Rates in the high hundreds per second and above are reached only approximately.
* **`stoppedEarly`** appears when the run ended before its bounds, with a `reason` and a `detail`. See [When a run fails or stops](#when-a-run-fails-or-stops).
* **Other blocks** appear only when the mode that fills them is on: `steps` for a scenario, `stages` for a stepped run, `intervals` and `warmup` for those flags, `openLoop`, `connections`, `churn`, `fanout` and `workers`. A default run's summary has none of them.

`--load-duration` stops new calls, but calls in flight are allowed to finish, so `elapsedMs` can exceed the window by up to one call. A run that reaches its `--load-duration` is measured over that whole window at least, so a `--load-rate 1` run over five seconds reports 1 call per second. Each call is still bounded by the server's request timeout (`requestTimeout` in the catalog or config file).

## Watching a run

* **Progress.** Every `--load-progress` seconds a line goes to stderr with the totals so far, plus the completion rate and the p50 and p99 of the successful calls over the last interval, such as `[load 12.0s] 1234 calls (1230 ok, 4 failed), 102.3/s, p50 12.1 / p99 40.2 ms`. It is prefixed `warm-up` during a warm-up and `stage N` in a stepped run. `--quiet` turns it off, and it never reaches stdout.
* **Time series.** `--load-interval <sec>` adds an `intervals` array: the run's calls bucketed by completion time, one entry per interval with empty ones included, so a GC pause or a slow leak in the middle of a run shows instead of averaging away. Each entry has `startMs` and `endMs`, then the same counts, rates, latencies and message tallies as the totals.
* **Warm-up.** `--load-warmup <sec>` runs that long first, over the same connections, and leaves those calls out of every figure. `--load-duration` and `--load-requests` bound the measured part only, and `warmup` reports what the warm-up ran. If the warm-up stops early, the run ends there and nothing is measured. It is refused with `--load-steps` and `--load-ramp`, where the first stage already plays that part.

## Saving every call

In the CLI, with `--load`, `--output <path>` writes one NDJSON line per measured call, for analysis the summary can't do: your own histogram, a scatter over time, or a join against server logs. The summary still goes to stdout.

```json theme={null}
{"seq":17,"worker":3,"startMs":412.5,"latencyMs":14.218,"outcome":"ok"}
{"seq":18,"worker":0,"startMs":415.02,"latencyMs":30001.4,"outcome":"error","message":"Request timed out"}
```

* `seq` is the run-wide call number and `worker` is the worker that made the call. `startMs` is measured from the start of the run, or of the stage in a stepped run.
* `outcome` is `ok`, `tool_error` (with the result's text as `message`) or `error` (with the thrown message). A scenario adds `step`, and a stepped run adds `stage`.
* Lines are in completion order. Warm-up calls are not written.
* `--output-format` is refused with `--load`. A file that can't be written exits `1` (`output_write_failed`) after the summary is printed.

## Varying the arguments

A server that caches results or dedupes identical requests looks far faster under one fixed argument than under real traffic. Two ways to vary each call's arguments can be used together:

```bash theme={null}
# a distinct id per call, and a random page from 1 to 50
mcp-inspector --cli <server> --method tools/call --tool-name lookup \
  --tool-arg id=user-{{seq}} --tool-arg page={{rand:1-50}} --load --load-requests 1000

# one argument object per line of args.ndjson, in turn
mcp-inspector --cli <server> --method tools/call --tool-name search \
  --load --load-args-file args.ndjson --load-duration 30
```

**Placeholders** work in any string value of a call's arguments (`--tool-arg`, `--tool-args-json`, an args-file row, and a scenario step's `args` and `uri`), and only in a `--load` run:

| Placeholder | Becomes |
| - | - |
| `{{seq}}` | The call's number in start order, from `1`. |
| `{{worker}}` | The index of the worker making it, from `0`. |
| `{{uuid}}` | A fresh random UUID (v4). |
| `{{rand:<min>-<max>}}` | A random integer from `min` to `max`, inclusive. |

A value that is exactly one numeric placeholder, like `page={{rand:1-50}}`, is sent as a number, so an integer-typed argument receives an integer. A placeholder inside other text, like `user-{{seq}}`, yields a string. Anything else in double braces is sent as written, so an argument that is itself a template is untouched. A `{{rand:…}}` with reversed or out-of-range bounds exits `1` (`load_args_invalid`) before anything connects. A `--tool-arg` value with no placeholder is typed by the tool's `inputSchema`, exactly as in a single [`tools/call`](/docs/2026-07-28/tools/inspector/cli), so `zip=10001` reaches a string-typed property as `"10001"`.

**`--load-args-file <file>`** is NDJSON, one JSON object per line. Each call takes the next row in turn (or a random one with `--load-args-random`), cycling, and merges it over the `--tool-arg` and `--tool-args-json` arguments, with the row winning on a shared key. Placeholders inside a row are substituted too. A file that can't be read, or a line that isn't a JSON object, exits `1` (`load_args_invalid`). It can't be combined with `--load-scenario`, whose steps carry their own `args`.

## Scenarios

Real traffic is rarely one tool with fixed arguments. `--load-scenario <file>` runs a weighted mix of `tools/call`, `resources/read` and `prompts/get` steps over the same connections and bounds:

```json theme={null}
{
  "steps": [
    {
      "name": "search",
      "method": "tools/call",
      "tool": "search",
      "args": { "query": "mcp" },
      "weight": 7
    },
    { "method": "resources/read", "uri": "docs://readme", "weight": 2 },
    {
      "method": "prompts/get",
      "prompt": "summarize",
      "args": { "style": "short" },
      "weight": 1
    }
  ]
}
```

```bash theme={null}
mcp-inspector --cli <server> --method tools/call \
  --load --load-scenario scenario.json --load-duration 30 --load-concurrency 20
```

* **The file** is that object or a bare array of steps. Each step has a `method` and what it calls (`tool`, `uri` or `prompt`), plus optional `args` (tools and prompts), `meta` (the request's `_meta`), `weight` (a positive number, default `1`) and `name`. Any other key is an error, so a typo such as `"argument"` fails the run instead of silently sending no arguments. Every problem with the file exits `1` (`load_scenario_invalid`) before anything connects.
* **The mix is exact, not random.** Steps are picked by smooth weighted round-robin, so weights `7:2:1` start exactly 7, 2 and 1 calls in every 10, interleaved, and two runs of the same scenario are comparable.
* **The summary** keeps its totals at the top level, so the thresholds judge the whole mix, and adds a `steps` array with each step's `name`, `method`, `target` and `weight` followed by the same counts, rates, latencies and messages as the totals, for that step alone.
* **Tools are checked up front; resources and prompts are not.** A missing tool exits `5` (`tool_not_found`) before the clock starts. A server may serve URIs or prompts it doesn't list, so a bad one shows up as that step's `errors`.
* `--load-scenario` replaces `--tool-name`, `--tool-arg`, `--tool-args-json` and `--tool-metadata`, so combining it with any of them is refused. `--method tools/call` is still required, since it selects the load mode.

## Stepped and ramped load

One concurrency or rate shows how a server behaves at one load level. To find where latency or errors start climbing, run consecutive stages at rising levels in one run, with one summary row per stage:

```bash theme={null}
# concurrency 10, 25, 50, then 100, 30 seconds each
mcp-inspector --cli <server> --method tools/call --tool-name search \
  --tool-arg query=mcp --load --load-steps 10,25,50,100 --load-step-duration 30

# rate from 50/s to 500/s over two minutes in 10 s stairs, over 200 workers,
# stopping at the first stage whose p99 tops 250 ms
mcp-inspector --cli <server> --method tools/call --tool-name search \
  --tool-arg query=mcp --load --load-ramp 50:500:120 --load-step-duration 10 \
  --load-step-by rate --load-concurrency 200 --load-max-p99 250 --load-stop-on-breach
```

* **`--load-steps <list>`** runs one stage per level. **`--load-ramp <from>:<to>:<sec>`** is a staircase of `sec / --load-step-duration` stages with levels spaced evenly from `from` to `to`, both included. Stairs rather than a continuous ramp give every level enough time to measure and a row of its own.
* **`--load-step-by`** says what a level sets. `concurrency` (the default) is calls in flight, so `--load-concurrency` is refused. `rate` is calls started per second over a fixed pool of `--load-concurrency` workers, so `--load-rate` is refused.
* **Each stage runs for `--load-step-duration`** seconds (default `10`), so `--load-duration` and `--load-requests` are refused. Connections are opened once and serve every stage.
* **The summary** keeps its totals at the top level, across every stage, and adds a `stages` array with one full summary per stage that ran, each carrying `stage`, `stepBy` and `level`.
* **Any early stop ends the run.** With `--load-stop-on-breach`, which needs a [threshold](#thresholds), so does the first stage that breaches one, with `stoppedEarly.reason` `threshold_breached`. Without it every stage runs, and the run still exits `10` if any stage breached.

## Open loop

By default `--load-rate` is closed-loop: a slot that no worker is free to take is dropped, so a server too slow for the rate is sent fewer requests and its latency looks healthier than its users would see. `--load-open-loop` keeps the rate grid as the arrival schedule instead:

* **No slot is dropped while the run lasts.** A slot that comes due while every worker is busy waits, and starts as soon as one frees.
* **Each call is timed from its scheduled start**, so the wait for a worker counts in its latency, and queueing behind a slow server shows in `latencyMs`.
* `--load-concurrency` still caps the calls in flight. Slots still waiting when the window closes are reported in `droppedSlots`, and the summary carries `"openLoop": true`.
* It needs `--load-rate`, or `--load-step-by rate`, whose stages then all run open loop.

## When a run fails or stops

The tool is looked up once before the clock starts, so a missing tool exits `5` instead of reporting a 100% error rate. Otherwise a completed run exits `0` whatever its error rate, because the summary is the result, unless a [threshold](#thresholds) is set.

A server that dies mid-run would otherwise turn the rest of the window into thousands of instant failures, so the run stops early once 50 calls in a row have thrown, or calls have done nothing but throw for a full second. Only thrown calls count: a tool error is the server answering. The summary covers what completed and carries `"stoppedEarly": { "reason": "consecutive_errors" }`, with a warning on stderr. The exit code is unchanged.

The first Ctrl+C or SIGTERM stops new calls, lets the in-flight ones finish, prints the summary of what completed with `stoppedEarly.reason` `interrupted`, and exits `130` (envelope `code` `interrupted`) without checking any threshold. A second Ctrl+C exits `130` immediately.

A load run does not prompt for OAuth step-up. A tool that needs scopes the session lacks fails every call, and the challenge shows in `errorMessages`. Run one plain `tools/call` of the tool first to grant the scopes, then load it.

## Thresholds

Set a threshold to gate a CI job on the run without parsing the summary:

```bash theme={null}
# fail the job if more than 1% of calls fail, or p99 is above 250 ms
mcp-inspector --cli <server> --method tools/call --tool-name search \
  --tool-arg query=mcp --load --load-requests 1000 \
  --load-max-error-rate 0.01 --load-max-p99 250
```

| Flag | Exits `10` when | Envelope `code` |
| - | - | - |
| `--load-max-error-rate <fraction>` | The share of failed calls is above this value (`0` to `1`). | `load_error_rate_exceeded` |
| `--load-max-p50 <ms>` | The p50 latency of the successful calls is above this many milliseconds. | `load_p50_exceeded` |
| `--load-max-p95 <ms>` | The same, for p95. | `load_p95_exceeded` |
| `--load-max-p99 <ms>` | The same, for p99. | `load_p99_exceeded` |
| `--load-min-throughput <n>` | Fewer than this many calls per second succeeded (`okThroughput`). | `load_throughput_below` |

* The full summary prints first either way. A breach then exits `10` with an error envelope on stderr. When several are breached, the message lists them all and the `code` names the first in the table's order.
* A value equal to the threshold passes. The error-rate check uses the exact share of failed calls (`toolErrors` plus `errors`, over `requests`), not the rounded `errorRate`, so `--load-max-error-rate 0` fails on a single failure.
* The latency checks judge the successful calls, so a run where half the calls fail instantly can't pass on the speed of its failures. A run where no call succeeded has no latency to compare, and fails. `--load-min-throughput` likewise counts only successful calls.
* A [stepped run](#stepped-and-ramped-load) is judged stage by stage, and the message names the first stage that breached.

## Comparing against a baseline

An absolute threshold has to be picked, and re-picked as the server changes. To gate on "no worse than last time" instead, save one run's summary and compare later runs against it:

```bash theme={null}
# on the release: save the summary
mcp-inspector --cli <server> --method tools/call --tool-name search \
  --tool-arg query=mcp --load --load-duration 30 --format json > baseline.json

# on each change: the same run, failing if anything is more than 10% worse
mcp-inspector --cli <server> --method tools/call --tool-name search \
  --tool-arg query=mcp --load --load-duration 30 \
  --load-baseline baseline.json --load-max-regression 10%
```

* **Four figures are compared:** p50 and p99 of the successful calls and `okThroughput` by relative change, and the error rate in percentage points, since a healthy baseline's error rate is usually `0` and any relative change from it is infinite.
* **The comparison prints on stderr** after the summary, one line per figure (dropped by `--quiet`). Without `--load-max-regression` it only reports. With it, a figure worse than the baseline by more than the budget exits `10` (`load_regression`). Absolute thresholds are judged first.
* **The two runs must have the same shape:** the same tool or scenario steps, concurrency, duration, request count, rate, open loop, connections, churn and stages. Otherwise the run exits `1` (`load_baseline_mismatch`) and lists every difference, rather than comparing numbers that mean different things. A stepped run is compared stage by stage.
* **The baseline is read before anything connects.** Either JSON shape is accepted: the CLI's `{ "result": … }` envelope, or the bare summary that mcpdo and a piped run print. A file that isn't a summary, or a baseline run that stopped early, exits `1` (`load_baseline_invalid`).

## Multiple sessions

By default all calls share one connection, so a run measures how a server copes with concurrent requests on a single session. `--load-connections <n>` opens `n` independent connections with the same transport, headers and OAuth. Use it to see per-session state, session setup cost, connection limits and contention that only appear across sessions.

* **HTTP and SSE only.** Over stdio, every connection would spawn its own server process, which tests `n` isolated servers rather than one server under `n` sessions. More than one connection over stdio exits `1` (`load_flag_conflict`).

* **`--load-concurrency` and `--load-rate` are totals across all connections.** Workers are split as evenly as the counts allow, so `--load-connections` can't exceed `--load-concurrency`.

* **Setup is excluded from latency.** Every connection opens before the clock starts. Their connect times are reported separately in `connections.connectMs`.

* **A connection that fails to open is not a call error.** The run continues on the connections that opened, and the failures are counted under `connections`, never in `errors` or `errorRate`:

  ```json theme={null}
  "connections": {
    "requested": 50,
    "opened": 48,
    "failed": 2,
    "connectMs": { "min": 8.2, "mean": 21.7, "p50": 19.4, "p90": 33.0, "p95": 38.1, "p99": 41.8, "p999": 41.8, "max": 41.8 },
    "errorMessages": [{ "message": "Too many sessions", "count": 2 }]
  }
  ```

* **OAuth.** The extra connections reuse the first connection's token and never start a sign-in of their own. Against a server that rotates refresh tokens, two connections refreshing an expired token at the same moment can lose a refresh, which shows up as call errors.

## Session churn

`--load-connections` opens its sessions once and keeps them, so session setup, per-session state and many short-lived sessions, which is what a server behind a gateway mostly sees, are never under load. With `--load-churn`, every worker connects, makes `--load-churn-calls` calls (default `1`), disconnects, and starts over:

```bash theme={null}
# 20 workers, each opening a fresh session for every 5 calls, for 30 s
mcp-inspector --cli https://example.com/mcp --method tools/call --tool-name search \
  --tool-arg query=mcp --load --load-concurrency 20 --load-duration 30 \
  --load-churn --load-churn-calls 5
```

* **Connecting is not in the call latency.** The sessions are reported in their own `churn` block: `opened`, `failed`, `closeFailed`, `connectMs` (handshake included) and the connect `errorMessages`. In [open loop](#open-loop), a call is timed from its scheduled start, so the connect is inside it there.
* **A session that fails to open is not a call error**, but it does count toward the early stop, so a server refusing every session stops the run in about a second.
* **HTTP and SSE only**, for the same reason as `--load-connections`, and not combined with it. Sessions use stored credentials only, so the CLI's first connection completes any sign-in.
* **`--load-rate` paces a session's turn**, connect included, so a slow handshake shifts calls off the even grid. Slots lost to failed or late connects show as `droppedSlots`.

## Notification fan-out

A request's latency says nothing about what it costs a server to fan `notifications/resources/updated` out to many subscribers, or how long each one waits. `--load-subscribe <uri>` opens `--load-subscribers` sessions (default `1`), subscribes each to the resource, and measures the notifications instead:

```bash theme={null}
# 50 subscribers; each call of update_doc should notify all of them
mcp-inspector --cli https://example.com/mcp --method tools/call \
  --tool-name update_doc --tool-arg id=1 --load --load-requests 100 \
  --load-subscribe docs://1 --load-subscribers 50

# no trigger: listen for 30 s to the server's own updates
mcp-inspector --cli https://example.com/mcp --method tools/call --load \
  --load-subscribe feed://live --load-subscribers 50 --load-duration 30
```

* **Triggered,** with a tool or scenario: each successful call is expected to update the resource once. Triggers run one at a time (`--load-concurrency` must be `1`), so each notification can be matched to its call, and delivery latency runs from that call's start.
* **Passive,** with no tool: nothing is called. The run listens for `--load-duration`, and delivery latency runs from the first subscriber's receipt of each update, so it measures the spread of the fan-out rather than its absolute cost.
* **After the run**, subscribers get `--load-subscribe-wait` seconds (default `2`) to catch up, and whatever hasn't arrived by then is missed. The `fanout` block reports `updates` (expected per subscriber), `delivered`, `missed`, `sessionsMissed`, `unexpected`, `deliveryMs`, and the setup costs `connectMs` and `subscribeMs`.
* A session that fails to open or subscribe is counted in `failed`, and the run continues with the rest. More than one subscriber needs an HTTP or SSE server, and the extra sessions use stored credentials only. Fan-out can't be combined with `--load-connections`, `--load-churn`, stepped load, `--load-warmup` or `--load-open-loop`.

## Multiple generator processes

One Node process has a ceiling, so at high load the Inspector itself can become the bottleneck rather than the server. In the CLI, `--load-workers <n>` spreads one run over `n` generator processes:

```bash theme={null}
# 400 in flight, 4000 calls/s, over 4 generator processes
mcp-inspector --cli https://example.com/mcp --method tools/call --tool-name search \
  --tool-arg query=mcp --load --load-concurrency 400 --load-rate 4000 \
  --load-duration 60 --load-workers 4
```

* **One run, split.** The CLI connects once, so any sign-in happens before a worker starts, then re-runs its own command as `n` child processes. Each takes an even share of `--load-concurrency`, `--load-requests` and `--load-rate`, and connects with stored credentials only. Everything else, such as the duration, warm-up, scenario and argument rows, applies to every worker as given.
* **One summary, merged exactly.** The workers send back their counts, error tallies and latency histograms, and the CLI merges them as if one recorder had seen every call. The summary gains `"workers": n`, and thresholds and baselines judge the merged result.
* **One stop reaches every worker.** If one worker stops early, the CLI stops the rest with the same `stoppedEarly` reason. Ctrl+C stops them all and still prints the merged summary. If a worker fails outright, the run exits with that worker's exit code (`load_worker_failed`) once the rest have stopped.
* **The rate and the mix hold across processes.** Each worker's rate grid is offset so the processes interleave into one even spacing, and `{{seq}}` and `{{worker}}` stay unique across them. Progress lines add up every worker's latest report, with the slowest worker's p50 and p99, while the final summary's latencies are exact.
* `n` can't exceed `--load-concurrency` or `--load-requests`. HTTP and SSE only, since each worker opens its own session. Not combined with stepped load, `--load-interval`, `--load-connections`, `--load-churn`, `--load-subscribe` or `--output`. mcpdo has no `--load-workers`, because its run happens inside the daemon on the connection it holds.

## On an mcpdo connection

`mcpdo tools/call --load` takes every flag above except `--output` and `--load-workers`. The default `--format text` prints the same readable summary table as the CLI, with progress lines on stderr while the run goes. `--format json` prints the summary object itself, with no `{ "result": … }` envelope, like every other mcpdo command, and asks the daemon for no progress lines. A breached threshold or baseline exits `10` after the summary is printed, with the same envelope `code` the CLI uses.

How a run differs on a daemon connection:

* **The run happens inside the daemon**, on the connection's live client with its transport, headers and OAuth tokens. The `mcpdo` process makes one round trip for the whole run, so a long `--load-duration` or a long staircase of stages is not cut off. The connection's request timeout still applies to each call.
* **Files are read by `mcpdo`, not the daemon.** A `--load-scenario`, `--load-args-file` or `--load-baseline` path is relative to your working directory. The parsed contents travel to the daemon with the run.
* **Later commands on the same connection wait for it.** A connection runs [one call at a time](/docs/2026-07-28/tools/inspector/mcpdo#addressing-a-connection), and the load run is one call, so a `tools/list` sent mid-run starts when the run ends. Other connections, and a `logging/tail` or `resources/subscribe` stream that is already running, are unaffected.
* **Ctrl+C ends the run.** No more calls start and the in-flight ones are cancelled, so the connection is free at once. No summary is printed, since the caller has gone.
* **A dropped connection ends the run early** with a summary of what completed, marked `"stoppedEarly": { "reason": "connection_lost" }`. Calls that were in flight when it dropped count as `errors`, under `errorMessages` as `AbortError: load run stopped: <detail>`. A server that keeps failing calls while the connection stays up stops the run with `consecutive_errors`, as in the CLI. The next command revives the connection as usual.
* **Extra sessions open inside the daemon.** `--load-connections`, `--load-churn` and `--load-subscribers` open their sessions from the connection's stored settings, using stored credentials only, so connect first. The connection's own client is always the first session. The extras never appear in `connections/list`, and they close when the run ends.
* **A connection already subscribed to the `--load-subscribe` resource**, through a running `resources/subscribe` stream, is listened on during the run and left subscribed after it.
* **Elicitations are cancelled.** No call can be answered in the middle of a run, so a server that elicits during one sees each request cancelled. Use `connect --elicit off` to keep the server from asking.