# mcpdo connection client
Source: https://modelcontextprotocol.io/docs/2026-07-28/tools/inspector/mcpdo

Connect to an MCP server once, then run many commands against that named connection

`mcpdo` is an **experimental** command-line client that ships in the `@modelcontextprotocol/inspector` package alongside `mcp-inspector`. Where the [CLI client](/docs/2026-07-28/tools/inspector/cli) connects, runs one `--method` and disconnects, `mcpdo` **connects once** and keeps the connection open, so you can run many commands against it from any shell, the way `ssh-agent` keeps keys loaded.

| | `mcp-inspector --cli` | `mcpdo` |
| - | - | - |
| **Lifecycle** | Connect, one `--method`, disconnect | Connect once, many commands |
| **State** | None between runs | Named connections held by a daemon |
| **Best for** | CI assertions, one JSON blob per run | Exploring a server, agent tool use, multi-step flows over one session (tasks, subscriptions, elicitation) |

Connections are held by a local background daemon, `mcpdod`, which `mcpdo` starts on demand and stops after its last connection closes. You never start it by hand. What it exposes, and how it is protected, is described under [The mcpdo connection daemon](/docs/2026-07-28/tools/inspector/security#the-mcpdo-connection-daemon).

Watch the [mcpdo tutorial video](https://www.youtube.com/watch?v=_a6eG0y156k).

## Install

`mcpdo` is a second bin in the same package, so install the package globally, or run it through `npx -p`:

```bash theme={null}
npm install -g @modelcontextprotocol/inspector
mcpdo --help

# or without installing
npx -p @modelcontextprotocol/inspector mcpdo --help
```

## Quickstart

```bash theme={null}
mcpdo servers/list                            # catalog entries you can connect
mcpdo connect my-server                       # connect a catalog entry
mcpdo @my-server tools/list
mcpdo @my-server tools/call echo message:=hi
mcpdo @my-server resources/read file:///tmp/notes.txt
mcpdo connections/list                        # what's open
mcpdo disconnect my-server
```

### Passing arguments

`tools/call` takes `key:=value` positionals, `--tool-arg key=value` pairs, one inline JSON object, or `--tool-args-json`, one style per call. `key:=value` and `--tool-arg` values are typed by the tool's input schema, as in the [CLI](/docs/2026-07-28/tools/inspector/cli#passing-arguments): a property declared `"type": "string"` gets the text as typed (`zip:=10001` sends `"10001"`), a `number`, `integer`, `boolean`, `object` or `array` property is JSON-parsed, and a value that doesn't parse to that type is a usage error naming the key. An inline JSON object and `--tool-args-json` are sent verbatim.

`mcpdo help`, or `mcpdo <command> --help`, prints the full, authoritative list of commands and flags.

## Choosing what to connect

`connect` takes a catalog entry name or an ad-hoc target:

```bash theme={null}
mcpdo connect my-server                        # from the default catalog
mcpdo connect my-server --config ./mcp.json    # from a read-only config file
mcpdo connect https://example.com/mcp          # ad-hoc HTTP/SSE server
mcpdo connect node build/index.js              # ad-hoc stdio server
```

The catalog and `--config` behave exactly as for the other clients (see [Configuration and flags](/docs/2026-07-28/tools/inspector/configuration#choosing-servers)): the default catalog is `~/.mcp-inspector/mcp.json`, overridable with `--catalog` or `MCP_CATALOG_PATH`. `servers/list` and `servers/show <name>` read entries from disk. `connections/*` shows what the daemon currently holds. There are no commands to edit the catalog; edit the file directly.

A stdio server runs with the working directory and command resolution of the shell that ran `connect`, not of the daemon, so relative paths and bare command names mean what you would expect.

## Addressing a connection

A catalog connection is named after its entry. An ad-hoc one is named after its first token (`node`, `docker`, or the URL itself) unless you name it at connect time with `@name`:

```bash theme={null}
mcpdo connect @api https://example.com/mcp
```

Name the connection on each command with `@name`, or with `--connection <name>` (shorthand `--conn`). A connection named after a URL can only be addressed with `--conn <url>`, since `@name` takes only letters, digits, `_`, `.` and `-`:

```bash theme={null}
mcpdo @my-server tools/list
mcpdo --conn my-server tools/list
```

Omitting the name falls back to the most recently used connection, but only on an interactive TTY. From a script or an agent, where stdin is not a TTY, an unqualified command is an error, so that a background job never acts on whichever server you last used. Set `MCP_ALLOW_DEFAULT_CONNECTION=1` to allow the fallback anyway.

`mcpdo connections/use <name>` sets the most recently used connection without sending anything to the server.

Connections **self-heal**: a dropped transport (an expired HTTP session, an exited stdio child) is re-dialed transparently on next use with the stored credentials. Only an `auth_required` error needs you to run `connect` again.

A connection runs **one call at a time**. Commands against it from other shells queue behind the call in flight, and while a call is parked on an [elicitation](#elicitation), new calls on that connection are refused until it is answered. A long call does not block other connections.

`tools/call --load` load-tests a tool over the connection. See [Load testing](#load-testing).

## Tasks

On a legacy connection, a plain `tools/call` refuses a tool that requires task support. Add `--task` to make a task-augmented call. `--task` applies to legacy servers only. On a modern connection the server decides per request whether to return a task, and the flag changes nothing on the wire. The call still **blocks** until the task finishes, then prints the final result:

```bash theme={null}
mcpdo @my-server tools/call --task start_job size:=large   # task-augmented call on a legacy connection
```

If the task reaches `input_required`, its question is handled like any other [elicitation](#elicitation).

## Events

The [Events extension](/extensions/events/overview) (`io.modelcontextprotocol/events`) is defined only for the 2026-07-28 protocol and later, so connect with `--era modern` (or a catalog entry with `protocolEra: "modern"`). Against a legacy connection, or a server that doesn't advertise it, every `events/*` command fails with `events_unsupported` without sending anything.

```bash theme={null}
mcpdo @my-server events/list                                       # event types, every page
mcpdo @my-server events/poll deploy.completed region:=us-west1 --cursor cur_3
mcpdo @my-server events/stream incident.created                    # push; Ctrl+C to stop
```

* `events/list` reports, under `excluded`, any type left out for an invalid `x-mcp-header` annotation.
* `events/poll <name> [key:=value…]` (or `--event-name` / `--event-arg`) is **one** poll. It prints the occurrences and the `cursor` to pass back with `--cursor` next time; without `--cursor` it starts from now.
* `events/stream <name> [key:=value…]` opens a push subscription on the connection and writes one line per message (`subscribed`, `active`, `event`, `gap`, `error`, `reconnect`) until Ctrl+C. Each `event` line says whether its payload matched the type's schema (`valid`, `invalid` with a `payloadError`, or `unchecked`). When the server ends the subscription, the last line is `terminated`, with the reason, and the command exits, so a script reading to EOF sees the end. `--cursor` resumes the stream from a position.

Reconnecting from the last cursor, de-duplication by `eventId`, and payload validation come from the same subscription engine the TUI and web client use. Payloads are untrusted and printed only as JSON.

## Load testing

`tools/call --load` is the one-shot CLI's load mode, run against an open connection, with the same flags, defaults, thresholds and summary fields.

```bash theme={null}
# 20 calls in flight for 30 seconds
mcpdo @my-server tools/call search query:=mcp --load --load-concurrency 20 --load-duration 30
```

The run happens inside the daemon, so later commands on the same connection wait for it, and Ctrl+C cancels the in-flight calls and prints no summary. [Load testing](/docs/2026-07-28/tools/inspector/load-testing#on-an-mcpdo-connection) covers how a run behaves on a daemon connection, and the rest of that page covers every flag and field.

## Output

| Flag | Output |
| - | - |
| `--format text` (default) | Human-readable, with ANSI styling on a TTY unless `--plain` or `NO_COLOR` is set. |
| `--format json` | The pretty-printed payload, with no `{ result }` envelope. For scripts and agents. |

The global flags are `--format`, `--plain`, `--connection` / `--conn`, `--catalog` / `--config`, and `--stored-auth-only`. They may go before or after the subcommand, but before any `--`. The `@name` shorthand must come before the subcommand.

Server-controlled text is terminal-safe. In human-readable output (results, elicitation prompts, daemon errors), control characters are replaced with visible stand-ins (ESC shows as `␛`). `--format json` escapes them as `\uXXXX`, so a server can't rewrite your terminal while the parsed values stay unchanged.

On failure, `mcpdo` writes the same single-line JSON error envelope to stderr, with the same exit codes and `code` names, as the [one-shot CLI](/docs/2026-07-28/tools/inspector/cli#exit-codes-and-error-envelopes).

## Authorization

`mcpdo` shares `oauth.json` and the secret store with the other Inspector clients, so a server you have already authorized elsewhere connects without a prompt. OAuth runs at **connect time**. Mid-session step-up is handled by the one-shot CLI, not by `mcpdo`.

| Command | Effect |
| - | - |
| `mcpdo connect <name> --relogin` (`-r`) | Clear this server's stored tokens before connecting (HTTP/SSE only), so it signs in fresh if the server requires auth. |
| `mcpdo disconnect <name> --clear-auth` (`-c`) | Close the connection **and** clear its stored tokens, so the next `connect` signs in fresh. |
| `mcpdo connect <name> --oauth-debug` | Print each OAuth step to stderr in the CLI's [`[oauth]` trace format](/docs/2026-07-28/tools/inspector/cli#authorization-in-scripts), with tokens, codes and secrets redacted. The sign-in then runs in the foreground before the daemon dials, so it blocks even without a TTY. It traces `connect` only, not a refresh the daemon makes later. |
| `mcpdo connect <name> --dpop` | Sender-constrain the server's tokens with [DPoP](https://datatracker.ietf.org/doc/html/rfc9449) for this connection. A catalog entry's `oauth.dpop: true` already does this; the flag is the only way to set it for an ad-hoc target. It applies under enterprise-managed authorization too. |
| `mcpdo auth/show <url-or-name>` | Summarize a stored access token without printing it: for a JWT, its decoded claims (issuer, audience, subject, client, scopes, issued-at and expiry relative to now; the signature is **not** verified), and for an opaque token, the `scope` and `expires_in` from the token response. |
| `mcpdo auth/list` | Stored credentials, each annotated with the catalog or connection names it is "known as", and `● live` when an open connection holds it. |
| `mcpdo auth/clear <url-or-name>` | Clear one stored credential, by store URL or friendly name. `--all --yes` clears every one. |
| `mcpdo auth/ema-login` / `auth/ema-status` / `auth/ema-logout` | Enterprise-managed authorization: sign in to the IdP once, then connect to EMA servers silently. `mcpdo connect <name> --ema` treats a catalog entry as enterprise-managed for that connect, overriding its `oauth.enterpriseManaged`. It needs the entry's OAuth client ID and secret, so it cannot be used with an ad-hoc target. |

When a browser sign-in is needed and neither stdin nor stderr is a TTY (and `MCP_AUTO_OPEN_ENABLED` is not forced on), `connect` exits `0` immediately with `pendingAuth: true` and an `authUrl`. Relay that URL to whoever will sign in. The connection completes on its own once they do: the next real command against it finishes the connection, and `connections/list` reports `pendingAuthSignedIn` in the meantime. Don't reconnect to fix a pending sign-in.

On a host with no OS keychain, `mcpdo` stores tokens in the shared `secrets.json` file, never in memory, because its commands and the daemon are separate processes. That file is plaintext unless you supply a key; see [Where secrets are stored](/docs/2026-07-28/tools/inspector/configuration#where-secrets-are-stored).

## Elicitation

When a server asks a question mid-call (a legacy `elicitation/create`, a modern MRTR round, or a task that reaches `input_required`):

* **On an interactive TTY**, `mcpdo` prompts inline. Form mode renders one prompt per field with a review step. URL mode prints the URL and waits for you to confirm you finished.
* **From a script or agent** (`--format json`, or no TTY), the command returns `elicitationPending` with an `elicitationId`, and the call stays **parked** on the daemon. Answer it from any shell:

```bash theme={null}
mcpdo elicitation/respond <elicitationId> approved:=true   # form fields as key:=value or JSON
mcpdo elicitation/respond <elicitationId> --done           # URL mode: I finished
mcpdo elicitation/respond <elicitationId> --decline        # form mode only
mcpdo elicitation/respond <elicitationId> --cancel         # either mode
```

A parked elicitation is cancelled after 10 minutes, and a connection holds one at a time; until it is answered, other calls on that connection are refused. URL mode is never auto-accepted. To keep a server from asking at all, connect with `--elicit off`. `--elicit url`, `form` or `both` (the default) choose which modes are advertised.

## Protocol eras

`mcpdo` negotiates the same [protocol eras](/docs/2026-07-28/tools/inspector/protocol-eras) as the other clients. `connect --era legacy|auto|modern` overrides a catalog entry's `protocolEra`, and is the only way to set it for an ad-hoc target. `connections/list` tags each connection `[legacy]` or `[modern]`, and `connections/show <name>` gives the negotiated version, server info, capabilities, and the supported-versions list when the server was probed.

## The daemon

| Command | Effect |
| - | - |
| `mcpdo daemon status` | Whether a daemon is running, and its connections and idle countdown. |
| `mcpdo daemon stop` | Close every connection and stop the daemon. |
| `eval "$(mcpdo private)"` | Give this shell its own daemon and connections. |

By default every shell you run `mcpdo` from shares one daemon, so a connection opened in one terminal is usable in another. `mcpdo private` exports `MCP_INSPECTOR_DAEMON_DIR` and `MCP_INSPECTOR_DAEMON_TOKEN` so the current shell gets a separate daemon. That keeps connections apart; it is not a security boundary against other processes running as you.

The daemon exits about a minute after its last connection closes. Before sending anything, `mcpdo` checks that the daemon proves it holds the daemon token, so an impostor listening on the daemon's socket or pipe receives nothing. It also compares releases: a daemon from another release of the package is refused with `daemon_version_mismatch`, so after upgrading, run `mcpdo daemon stop` and the next command starts a fresh one. A daemon from a release that predates the token check fails it with `daemon_unverified`, and `mcpdo daemon stop` can't reach it either; end it with `pkill mcpdod` (Task Manager on Windows).

## Isolating untrusted stdio servers

The daemon's token controls who can **command** the daemon, not what a server can **do**. A stdio server runs with your full user privileges. To contain one you don't fully trust, make the stdio command a container:

```bash theme={null}
mcpdo connect @sandboxed -- docker run -i --rm --network none -v "$PWD:/work:ro" <server-image>
```

Without `@sandboxed`, the connection would be named `docker`.

Adjust the network and mount flags to what the server needs. HTTP and SSE servers run no local code, so they need no process isolation.

## Environment variables

`mcpdo` reads the same catalog, storage and secret-store variables as the other clients (see [Environment variables](/docs/2026-07-28/tools/inspector/configuration#environment-variables)), plus these:

| Variable | Effect |
| - | - |
| `MCP_INSPECTOR_DAEMON_DIR` | Directory holding the daemon's socket, lock, token and log. Defaults to `MCP_STORAGE_DIR` when set, else `~/.mcp-inspector`. Set by `mcpdo private`. |
| `MCP_INSPECTOR_DAEMON_TOKEN` | IPC token to present to, or start, the daemon. Unset, the `mcpdo` command that starts the daemon generates one, and the daemon publishes it to `mcpdod.token`. Set by `mcpdo private`. |
| `MCP_ALLOW_DEFAULT_CONNECTION` | `1` lets a command without `@name` / `--connection` use the most recently used connection even when stdin is not a TTY. |

## Using mcpdo from a coding agent

The package ships an agent skill that teaches an agent to drive `mcpdo`: connections it holds then extend the agent's toolset, and it knows to relay sign-in URLs and answer parked elicitations. `mcpdo agent-help` prints the guide, `mcpdo agent-help --skill-path` prints the path of the installable skill file, and `mcpdo agent-help --instructions` prints a block to append to a project's `CLAUDE.md` or `AGENTS.md`. The skill can also be installed with `npx skills add modelcontextprotocol/inspector --skill mcpdo`.