# Protocol eras
Source: https://modelcontextprotocol.io/docs/2026-07-28/tools/inspector/protocol-eras

How the Inspector negotiates legacy vs. modern MCP, and how every feature is handled between protocol eras

The 2026-07-28 revision of MCP made substantial changes to the protocol. The Inspector therefore treats **protocol era** (legacy or modern, meaning before or as of that revision) as a first-class, per-server setting, orthogonal to the transport: the same HTTP URL can be inspected as a legacy server or as a modern one. Several tabs render meaningfully different UI and traffic depending on which era is in effect.

## The `Protocol Era` setting

Each server carries a `protocolEra` of `legacy`, `auto`, or `modern`. In the web client it lives in **Server Settings**; in a catalog or config file it is the `protocolEra` field; the CLI and TUI read it from that same file, and their `--protocol-era <legacy|auto|modern>` flag overrides it for a single run.

| Era | What the Inspector does at connect |
| - | - |
| `legacy` | **The default.** Plain `initialize`, no probing at all. |
| `auto` | Probe `server/discover` first, and fall back to `initialize` on any non-modern outcome. |
| `modern` | Pin exactly `2026-07-28`. No fallback, so a non-modern server fails loudly. |

> [!NOTE]
>
> **Why `legacy` is the default, and not `auto`.** A debugging tool must not
> auto-probe. A `server/discover` probe stalls against silent legacy stdio
> servers, and it pollutes the recorded transcript you came here to read. Opting
> into `auto` or `modern` is a deliberate act, so what you see in the Protocol
> tab is what your server would have seen from a client behaving the way you
> configured.

Once connected, the negotiated era is shown as a badge on the **Protocol** tab's Messages header and in **Connection Info**. On a modern connection, `server/discover` also supplies `capabilities` (including `extensions`), `instructions`, and the list of `supportedVersions`. The server's name and version arrive in the result `_meta` under `io.modelcontextprotocol/serverInfo`.

![](https://mintcdn.com/mcp/gk28X8wi_tbRYzej/images/inspector/settings-protocol-era.png?fit=max\&auto=format\&n=gk28X8wi_tbRYzej\&q=85\&s=34566c45f97c8af0e2c0d9ee0493b572)

Server Settings: the Protocol Era selector, with all three choices.

## Reproducing each era locally

Every section below ends with a **Reproduce with ...** pointer to a JSON config for one of the **composable test servers** shipped in the Inspector repository. Clone the repo and build the test servers:

```bash theme={null}
git clone https://github.com/modelcontextprotocol/inspector
cd inspector && npm install && npm run build
cd clients/web && npm run test-servers:build && cd ../..
```

Then, from the repo root, start a server from the config a section names:

```bash theme={null}
node test-servers/build/server-composable.js --config test-servers/configs/<name>.json
```

The server prints its URL on stderr. If the config's port is already in use, it binds the next free port, so use the printed URL rather than assuming the port. Add that URL as a server in the Inspector, with the Protocol Era the section names.

***

## Logging

> [tab] Legacy
>
> Logging is **session-scoped**. The client sends `logging/setLevel` once, and the server emits `notifications/message` at or above that level for the rest of the session.
>
> The **Logs** tab shows a **Set Active Level** selector plus a **Set** button. Choose a level, click Set, and subsequent server logs stream into the panel.
>
> Reproduce with `test-servers/configs/logging-legacy-http.json`.

> [tab] Modern
>
> `logging/setLevel` is **gone**. Instead the client opts in **per request**, by stamping `_meta["io.modelcontextprotocol/logLevel"]` on each outgoing request. A server MUST NOT emit `notifications/message` for a request that did not opt in.
>
> The **Logs** tab therefore shows a **Log Level per Request** control instead. Pick a level and every subsequent request carries the stamp, visible in the Network tab's request body. Logs emitted while handling a request ride that request's SSE response stream.
>
> Set the control to **Off** and the `logLevel` key is omitted entirely, so the same tool call produces no logs at all. That silence is correct behavior, not a bug.
>
> The per-server default is `debug` (opted in at the most verbose level, since the Inspector is a debugging tool); set `modernLogLevel: "off"` on a server to opt back out by default.
>
> Reproduce with `test-servers/configs/logging-modern-http.json`.

![](https://mintcdn.com/mcp/gk28X8wi_tbRYzej/images/inspector/logs-legacy.png?fit=max\&auto=format\&n=gk28X8wi_tbRYzej\&q=85\&s=ec5fddd86d1fe7ecc1ef83549798f33e)

Legacy: the Logs tab offers a session-scoped Set Active Level control, and a log arrives after calling send_notification.

![](https://mintcdn.com/mcp/gk28X8wi_tbRYzej/images/inspector/logs-modern.png?fit=max\&auto=format\&n=gk28X8wi_tbRYzej\&q=85\&s=85a1d7118a1e693930aefab8ca6b21a3)

Modern: the same tab instead offers Log Level per Request. The level is stamped on every outgoing request, and the log rides that request's stream.

***

## Resource subscriptions

> [tab] Legacy
>
> Clicking **Subscribe** on a resource sends `resources/subscribe`. The Subscriptions section lists the URI with no stream chrome. When the resource changes, the server emits `notifications/resources/updated` and the subscribed tile's last-updated time is stamped.
>
> Reproduce with `test-servers/configs/subscriptions-legacy-http.json`, which also serves an `update_resource` tool so you can drive the notification round-trip yourself.

> [tab] Modern
>
> The same **Subscribe** button instead sends **`subscriptions/listen`**, with a filter carrying `resourceSubscriptions` plus whichever `*ListChanged` opt-ins apply (such as `resourcesListChanged`). The subscription is confirmed when the server sends `notifications/subscriptions/acknowledged`.
>
> Because the subscription is now a long-lived stream rather than a session flag, the Subscriptions section grows a **stream-status badge** in its header that moves from `Connecting...` to `Listening`. If the stream drops, the badge shows `Reconnecting...` while the Inspector re-sends `subscriptions/listen`. It shows `Stream ended` once the stream closes for good. It shows `Not acknowledged` when the server answers the listen with a plain result and never sends the acknowledgement; the Inspector does not retry in that case.
>
> Reproduce with `test-servers/configs/subscriptions-modern-http.json`. To see the `Not acknowledged` state, use `test-servers/configs/subscriptions-never-acknowledged-http.json`. That server acknowledges your first subscription, then refuses every later listen, so subscribing to a second resource trips the badge.

![](https://mintcdn.com/mcp/gk28X8wi_tbRYzej/images/inspector/resources-subscriptions-modern.png?fit=max\&auto=format\&n=gk28X8wi_tbRYzej\&q=85\&s=5ca4c64c6783eb210fe54248f03de144)

A modern subscription: the Subscriptions section carries a LISTENING stream-status badge that a legacy subscription has no need for.

***

## Tasks

Tasks change the most between protocol eras, including *how the Inspector UI tab is gated*.

> [tab] Legacy
>
> The **Tasks** tab appears when the server advertises `capabilities.tasks`. Run a tool with **Run as task** enabled and the tab lists it, populated by `tasks/list` and polled with `tasks/get`. The completed payload is fetched with a **blocking `tasks/result`**, and **Cancel** sends `tasks/cancel`.
>
> Reproduce with `test-servers/configs/tasks-legacy-http.json`.

> [tab] Modern
>
> Tasks are an **extension** (`io.modelcontextprotocol/tasks`, [SEP-2663](/seps/2663-tasks-extension)), so the tab is gated on the server *advertising that extension* rather than on `capabilities.tasks`.
>
> There is no **Run as task** control on a modern connection. Task creation is server-directed, so the server decides per request whether `tools/call` returns a `CreateTaskResult` (`resultType: "task"`, visible in the Protocol and Network tabs). The Inspector polls **`tasks/get`** only; there is no `tasks/list`, so **Refresh** re-polls the handles the client already knows about. A completed task **inlines its result**, with no blocking `tasks/result` call.
>
> A task that needs more information moves to `input_required` and surfaces an embedded [elicitation](/specification/2026-07-28/client/elicitation) in the pending-request modal (the dialog the web client opens whenever a request is waiting on you). Answering it sends **`tasks/update`** carrying the `inputResponses`, and the next poll completes.
>
> Reproduce with `test-servers/configs/tasks-modern-http.json` (tools `modern_task` and `modern_input_task`).

![](https://mintcdn.com/mcp/gk28X8wi_tbRYzej/images/inspector/tasks-legacy.png?fit=max\&auto=format\&n=gk28X8wi_tbRYzej\&q=85\&s=777729bfc1b58b359808c8120d9597d3)

Legacy: the Tasks tab is populated from tasks/list, and the payload is fetched with a blocking tasks/result.

![](https://mintcdn.com/mcp/gk28X8wi_tbRYzej/images/inspector/tasks-modern.png?fit=max\&auto=format\&n=gk28X8wi_tbRYzej\&q=85\&s=8e90d128528463fd672537c79db2e1fe)

Modern: the client polls tasks/get on handles it already holds, and the completed task inlines its result; note resultType: complete in the full task object.

***

## Events

The [Events extension](/extensions/events/overview) (`io.modelcontextprotocol/events`, SEP-3415) exists only on the modern era. On a modern connection to a server that advertises it, the web client shows an **Events** tab for listing event types and subscribing by poll, push or webhook. The TUI has an Events pane, and the CLI and mcpdo offer the `events/*` methods. On a legacy connection the Inspector sends no `events/*` request and shows no Events tab, even when the server declares the extension in `initialize`.

Reproduce with `test-servers/configs/events-modern-http.json`. To confirm the legacy behavior, use `test-servers/configs/events-legacy-http.json`, a legacy server that (non-conformantly) advertises Events: its `get_event_stats` tool reports `legacyRequests: 0`.

***

## Multi-round tool results (MRTR)

On the modern era a tool can return `input_required` instead of a final result, embedding an [elicitation](/specification/2026-07-28/client/elicitation), a [sampling](/specification/2026-07-28/client/sampling) request, or a [`roots/list`](/specification/2026-07-28/client/roots) request. The client answers that embedded request and retries the `tools/call` under a fresh JSON-RPC id until the call reaches `complete`.

The Inspector drives MRTR **manually**, so each round pauses at the **pending-request modal**, tagged `input_required`, for you to answer. The Protocol view groups the whole exchange as one MRTR conversation rather than as unrelated calls.

`test-servers/configs/mrtr-showcase-http.json` bundles every shape in one modern server:

| Tool | What it exercises |
| - | - |
| `mrtr_confirm` | A single elicitation round. |
| `mrtr_two_step` | Two elicitation rounds, threaded through `requestState`. |
| `mrtr_sample` | An embedded sampling request, routed to the Sampling panel. |
| `mrtr_roots` | An embedded `roots/list`, answered silently from configured roots (no modal). |
| `mrtr_edge` | An `inputRequests`-only round, then a `requestState`-only round. |
| `mrtr_empty` | One elicitation round, then completes with an empty result (no `content`, no `structuredContent`). |
| `mrtr_loop` | Never completes, so the client stops at its `MRTR_MAX_ROUNDS` limit. |

> [!NOTE]
>
> The legacy pattern of a server calling `server.elicitInput` (the test servers'
> `collect_elicitation` preset) **errors** on a 2026-07-28 connection, because
> server-to-client requests aren't allowed there. MRTR is its modern
> replacement.

![](https://mintcdn.com/mcp/gk28X8wi_tbRYzej/images/inspector/mrtr-pending-request.png?fit=max\&auto=format\&n=gk28X8wi_tbRYzej\&q=85\&s=99f8acb7f845a12aed42bcea4d310fee)

An MRTR round paused at the pending-request modal, tagged input_required. Answering it retries the original request.

![](https://mintcdn.com/mcp/pUebPdrb6PY5_mfH/images/inspector/mrtr-protocol-conversation.png?fit=max\&auto=format\&n=pUebPdrb6PY5_mfH\&q=85\&s=b083d8127a7a67028fcd9702b25aeac1)

The monitoring sidebar's Protocol tab after mrtr_confirm completes. Both tools/call rounds sit inside one MRTR conversation, Round 1 tagged input_required and Round 2 complete, while unrelated traffic stays outside it.

***

## Tools: mirrored headers and excluded tools

[SEP-2243](/seps/2243-http-standardization) lets a tool annotate an argument with `x-mcp-header`, asking a Streamable HTTP client to mirror that argument's value into an `Mcp-Param-*` request header.

The Inspector surfaces both halves of that contract in the **Tools** tab:

* A tool with a **valid** annotation shows a **"Mirrored request headers (SEP-2243)"** section in its detail panel, for example `city -> Mcp-Param-City`.
* A tool with an **invalid** annotation (say, a header name of `"Bad Header"`, where the space makes it an invalid RFC 9110 token) appears struck through in the sidebar under an **"Excluded (SEP-2243)"** divider, with the reason on hover. A conforming client MUST drop such a tool from `tools/list`; the Inspector shows you *why* it was dropped instead of silently hiding it.

Reproduce with `test-servers/configs/xmcpheader-modern-http.json`.

> [!NOTE]
>
> On a modern connection the Inspector mirrors `x-mcp-header` arguments into
> `Mcp-Param-*` headers itself, in all three clients. In the **web** client the
> headers are added by the Inspector's Node backend, which issues the upstream
> request, so they reach the server even though the browser never sends them.

![](https://mintcdn.com/mcp/pUebPdrb6PY5_mfH/images/inspector/tools-sep2243.png?fit=max\&auto=format\&n=pUebPdrb6PY5_mfH\&q=85\&s=0e011c3012332c0a74d0f57fc84a5cf2)

get_weather shows its mirrored city -> Mcp-Param-City header, and the Network sidebar confirms the call carried mcp-param-city: Boston. invalid_header_tool is struck through under the Excluded (SEP-2243) divider.

### `-32602` error panels

A `tools/call` that rejects with `-32602` renders as a distinct **error panel**, on either era:

* **Unknown Tool**: when the message names a tool the server does not list. Reproduce by calling any name absent from the server's `tools/list`.
* **Invalid Parameters**: any other `-32602`. Reproduce with the `trigger_invalid_params` tool in the config above.

The two share one error code, so the Inspector reads the message to tell them apart. Any other error code renders as a generic failure.

***

## Network and Protocol: headers and the error taxonomy

The modern era standardizes a set of `Mcp-*` HTTP headers and introduces a richer JSON-RPC error taxonomy ([SEP-2243](/seps/2243-http-standardization) / [SEP-2575](/seps/2575-stateless-mcp)). The two monitoring tabs divide the work:

* The **Network** tab is the HTTP view: mirrored `Mcp-*` headers are highlighted and sentinel values decoded.
* The **Protocol** tab is the JSON-RPC view: each spec error renders distinctly rather than as a generic failure.

`test-servers/configs/modern-network-http.json` serves four tools that produce a real HTTP status plus a JSON-RPC error body, one per class:

| Tool | HTTP | JSON-RPC code | Meaning |
| - | - | - | - |
| `trigger_header_mismatch` | `400` | `-32020` | A required mirrored header was missing or wrong. |
| `trigger_missing_capability` | `400` | `-32021` | The request omitted a client capability the server requires. |
| `trigger_unsupported_version` | `400` | `-32022` | Unsupported version; supported versions in `data.supported`. |
| `trigger_method_not_found` | `404` | `-32601` | Method not found. |

![](https://mintcdn.com/mcp/gk28X8wi_tbRYzej/images/inspector/network-modern-headers.png?fit=max\&auto=format\&n=gk28X8wi_tbRYzej\&q=85\&s=7df4c01f5ab68aa7632ac3b5a5866b42)

The Network tab shows the HTTP layer; here, the 400 Bad Request the strict server answered with.

![](https://mintcdn.com/mcp/gk28X8wi_tbRYzej/images/inspector/protocol-modern-error.png?fit=max\&auto=format\&n=gk28X8wi_tbRYzej\&q=85\&s=d578ea8262ff327e4d61d3697937900b)

The Protocol tab renders the same failure as a typed spec error: -32022 UnsupportedProtocolVersion, with the versions the server does support.

***

## Cancellation

On a legacy connection, cancelling an in-flight tool call sends `notifications/cancelled`. On a modern Streamable HTTP connection the Inspector instead closes that request's own SSE response stream, which is the 2026-07-28 cancellation signal. Over stdio, cancellation is still `notifications/cancelled`.

Reproduce with `test-servers/configs/cancellation-modern-http.json`: run `slow_task`, click **Cancel** after a few seconds, and the server's terminal prints how far the task got before it stopped.

***

## Sessions

A legacy Streamable HTTP connection may carry a server-assigned session id (`Mcp-Session-Id`), which the client tears down with an HTTP `DELETE`. A modern connection is **sessionless and per-request**: with no session id the client SDK sends no `DELETE` to the server, so disconnect is purely local.

A legacy connection also opens a standalone `GET` notification stream after `initialize`, to carry notifications that do not belong to any request. The legacy-only **Suppress Notification Stream** option in **Server Settings** skips that stream, so you can inspect a server that cannot serve a second concurrent request. Modern connections never open the stream, so the option does not apply to them.

This has a practical consequence for your own test servers. A stateless modern handler constructed per request cannot hold state between calls, which is why `test-servers/configs/subscriptions-modern-http.json`, unlike its legacy counterpart, omits an `update_resource` tool: the mutation would run against a throwaway server instance and be invisible to the next read.