# Recipes
Source: https://modelcontextprotocol.io/docs/2026-07-28/tools/inspector/recipes

Practical guides for transports, importing configs, reviewing MCP Apps, Docker, network hosting, and persistent connections with mcpdo

## Connecting stdio vs. HTTP servers

### stdio

A stdio server is a process the Inspector spawns. Everything positional is the command line:

```bash theme={null}
mcp-inspector node build/index.js -- --verbose --config /etc/myserver.conf
```

Put `--` before any arguments meant for your server. Without the separator, `--verbose` would be
parsed by the Inspector and never reach the server.

Give the process environment variables with `-e` and a working directory with `--cwd`:

```bash theme={null}
mcp-inspector -e API_KEY=abc123 -e REGION=us-east-1 --cwd ~/projects/my-server \
  node build/index.js
```

The server's `stderr` lands in the **Console** tab (web) or the Console tab (`o`, TUI), which is where most stdio servers put their diagnostics, so check there first when a connection fails for no visible reason.

### HTTP and SSE

```bash theme={null}
mcp-inspector --server-url https://api.example.com/mcp --transport http \
  --header "X-Tenant: acme"
```

`--transport` accepts `http` (Streamable HTTP) and `sse`. If the server is protected, see [Authorization](/docs/2026-07-28/tools/inspector/authorization): no setup is needed in advance, because when the server answers `401` the Inspector runs the OAuth flow described there and retries the connection.

For an HTTP server, also decide its [protocol era](/docs/2026-07-28/tools/inspector/protocol-eras). The default is `legacy`; set `modern` or `auto` in Server Settings (or `protocolEra` in the catalog file) to exercise the 2026-07-28 behavior. For an ad-hoc target, pass it at launch with `--protocol-era legacy|auto|modern`.

## Importing an existing client config

On the Servers screen, **Add Servers** can import MCP servers you have already configured
elsewhere instead of retyping them. It parses Claude Desktop, Cursor, Cline, and VS Code client
configs directly, and it also reads a server's own [MCP Registry](/registry/about) `server.json`.

A `server.json` import shows a launch preview before anything is saved: the exact command the Inspector will run and the value of every environment variable it sets. Variables that change what the command runs, such as `NODE_OPTIONS` or `npm_config_registry`, are flagged as runtime control, and you must confirm them before the server can be added.

Import merges into the active [catalog](/docs/2026-07-28/tools/inspector/configuration#choosing-servers)
(the Inspector's writable server list). When an imported server's id is already taken, you
choose whether to overwrite, skip or rename it. If you'd rather
not touch your catalog at all, launch against the foreign file read-only instead:

```bash theme={null}
mcp-inspector --config ~/Library/Application\ Support/Claude/claude_desktop_config.json
```

`--config` guarantees the file is served as-is and never written, seeded, or migrated.

![](https://mintcdn.com/mcp/gk28X8wi_tbRYzej/images/inspector/import-config.png?fit=max\&auto=format\&n=gk28X8wi_tbRYzej\&q=85\&s=c9f5229c2d827f4bcab37938879f21f2)

Add Servers offers import from an existing client config or from a registry server.json.

## Reviewing an MCP App

[MCP Apps](/extensions/apps/overview) are tools that carry a UI widget. For an automated reviewer (CI or an agent), use the CLI for every check that returns JSON, and open a browser only to inspect the rendered widget.

**1. Probe the security posture without calling the tool**

```bash theme={null}
mcp-inspector --cli --transport http --server-url https://example.com/mcp \
  --method tools/call --tool-name <tool> --app-info --advertise-apps
```

`--advertise-apps` makes the CLI claim MCP Apps support at `initialize`. It is off by default because the CLI cannot render an app, but a server that shows its app tools only to app-capable clients would otherwise report no app.

One JSON line on stdout; exit `0` if the tool has an app, `2` if not, so an `&&` chain short-circuits:

```json theme={null}
{
  "hasApp": true,
  "toolName": "get_pros",
  "resourceUri": "ui://pros/view.html",
  "csp": { "connectDomains": ["https://api.example.com"] },
  "permissions": { "clipboardWrite": {} },
  "prefersBorder": true,
  "resourceMimeType": "text/html;profile=mcp-app"
}
```

`csp` and `permissions` (and `domain`, when the resource declares one) live on the UI **resource** rather than the tool, so `--app-info` reads that resource. The tool is never called.

**2. Get the full result payload, still with no browser**

```bash theme={null}
mcp-inspector --cli --transport http --server-url https://example.com/mcp \
  --method tools/call --tool-name <tool> --tool-args-json '{"zip":"10001"}' --format json
```

**3. Launch the web Inspector once, loopback-only**

```bash theme={null}
TOKEN="$(openssl rand -hex 24)"
HOST=127.0.0.1 CLIENT_PORT=6274 MCP_SANDBOX_PORT=6275 \
MCP_AUTO_OPEN_ENABLED=false MCP_INSPECTOR_API_TOKEN="$TOKEN" \
mcp-inspector --web &
```

Pinning `MCP_SANDBOX_PORT` keeps the address explicit: the app's UI is served from a separate sandbox port, and your automation needs to know where it is.

**4. Navigate one deep link to a rendered widget**

```
http://127.0.0.1:6274/?serverUrl=<encoded url>&transport=http&autoConnect=<TOKEN>&openApp=<tool>&appArgs=<base64url(JSON)>&autoOpen=<TOKEN>
```

`appArgs` is the tool's arguments as base64url-encoded JSON, and every deep-link parameter is described under [Deep links](/docs/2026-07-28/tools/inspector/web#deep-links). `autoConnect` and `autoOpen` must both equal the session token, since `autoOpen` fires a tool call straight from the URL and needs the same gate as `autoConnect`.

**5. Wait on a deterministic signal instead of sleeping**

The Apps screen exposes a stable automation contract. Poll these attributes instead of sleeping:

| Selector | Attribute | Values |
| - | - | - |
| `[data-testid="apps-form"]` | `data-app-status` | `idle`, then `loading`, then `ready` or `error` (on `error`, `data-app-error` carries the reason) |
| `[data-testid="connection-status"]` | `data-status` | `disconnected`, `connecting`, then `connected` or `error` (`data-error-message` has the detail) |
| `[data-testid="connection-status"]` | `data-deeplink` | `parsed`, `rejected`, or `none` (`none` means no deep link was given, `rejected` means one was refused) |

## Docker

A container image is published to GitHub Container Registry for `linux/amd64` and `linux/arm64`:

```bash theme={null}
docker run --rm -p 127.0.0.1:6274:6274 ghcr.io/modelcontextprotocol/inspector
```

Read the [session token](/docs/2026-07-28/tools/inspector/web#the-session-token) from the container logs, or pin it with `-e MCP_INSPECTOR_API_TOKEN=<value>`.

The image defaults to `--web`, bound to `0.0.0.0:6274` with browser auto-open off, and runs as the non-root `node` user (uid `1000`), which cannot modify the installed package. Its entrypoint is [`tini`](https://github.com/krallin/tini), which reaps the processes that `npx`-launched stdio servers leave behind and forwards signals, so `docker run --init` is unnecessary (add `--init` only if you override the entrypoint). It sets `DANGEROUSLY_BIND_ALL_INTERFACES=true` because a container must bind the wildcard address to be reachable through `-p`.

> [!WARNING]
>
> **Keep the `127.0.0.1:` prefix on every published port.** A bare `-p
>     6274:6274` publishes on every host interface, putting a backend that spawns
> processes, and the page that discloses its token, on your local network. The
> image's `DANGEROUSLY_BIND_ALL_INTERFACES` covers the container's interfaces,
> not the host's. See [Publish the port on loopback
> only](/docs/2026-07-28/tools/inspector/security#publish-the-port-on-loopback-only).

To use the **Apps** tab, also publish the MCP Apps sandbox port, `6275`, and `6278` for an app that declares `_meta.ui.domain`. Publish each on the same port number inside and out, since the browser is handed the in-container port:

```bash theme={null}
docker run --rm -p 127.0.0.1:6274:6274 -p 127.0.0.1:6275:6275 \
  ghcr.io/modelcontextprotocol/inspector
```

### Keeping your servers and secrets

The server list, OAuth state and secrets live under `/home/node/.mcp-inspector`, in the container's writable layer, so `--rm` discards them and every run starts empty. Mount a volume there to keep them:

```bash theme={null}
docker run --rm -p 127.0.0.1:6274:6274 \
  -v mcp-inspector-data:/home/node/.mcp-inspector \
  ghcr.io/modelcontextprotocol/inspector
```

A container has no OS keychain, so where secrets go depends on that volume:

| Situation | Secret store | Survives a restart? |
| - | - | - |
| **No volume** on `/home/node/.mcp-inspector` | Memory | No, session only |
| **With** that volume | `secrets.json` on the volume, mode `0600` | Yes |

If you bind-mount a host directory instead of a named volume, it keeps its host ownership, so on Linux add `--user "$(id -u):$(id -g)"` or `chown` it to uid `1000`, or saves fail with `EACCES`. Don't bind-mount the secrets file on its own: it isn't recognized as durable, and it can't be replaced atomically.

> [!WARNING]
>
> **Mounting that volume turns on file storage of secrets, and without a key the file is plaintext.** Every OAuth token acquired, and every client secret and stdio `env:` value you save, is then written to `secrets.json` on the volume. It is readable by root and every member of the host's `docker` group, and by anyone who gets a backup, snapshot or copy of the volume.
>
> Give it a key, generated into a file that only you can read and that sits outside the volume, its backups and any repository:
>
> ```bash theme={null}
> mkdir -p ~/.config/mcp-inspector
> (umask 077 && openssl rand -base64 32 > ~/.config/mcp-inspector/secret-key)
> ```
>
> Even encrypted, secrets on disk carry moderate risk. See [what the file store protects against](/docs/2026-07-28/tools/inspector/security#what-the-file-store-protects-against).

Hand the key to the container **as a file** with `MCP_INSPECTOR_SECRET_KEY_FILE`, not as an environment variable. A key passed with `-e MCP_INSPECTOR_SECRET_KEY=…` is readable by anyone who can run `docker inspect` or `docker exec`.

> [tab] docker run
>
> ```bash theme={null}
> docker run --rm -p 127.0.0.1:6274:6274 \
>   -v mcp-inspector-data:/home/node/.mcp-inspector \
>   -v "$HOME/.config/mcp-inspector/secret-key:/run/secrets/mcp_inspector_secret_key:ro" \
>   -e MCP_INSPECTOR_SECRET_KEY_FILE=/run/secrets/mcp_inspector_secret_key \
>   ghcr.io/modelcontextprotocol/inspector
> ```

> [tab] Compose secrets
>
> ```yaml theme={null}
> services:
>   inspector:
>     image: ghcr.io/modelcontextprotocol/inspector
>     ports: ["127.0.0.1:6274:6274"]
>     volumes: ["mcp-inspector-data:/home/node/.mcp-inspector"]
>     environment:
>       MCP_INSPECTOR_SECRET_KEY_FILE: /run/secrets/mcp_inspector_secret_key
>     secrets: [mcp_inspector_secret_key]
> secrets:
>   mcp_inspector_secret_key:
>     file: ${HOME}/.config/mcp-inspector/secret-key
> volumes:
>   mcp-inspector-data:
> ```

Without Swarm, Compose secrets are bind mounts that keep the host file's owner and mode, so the `0600` key file must be owned by uid `1000`. On a Linux host where your uid is different, run `sudo chown 1000 ~/.config/mcp-inspector/secret-key` rather than loosening its mode. Supply the **same** key on every run.

If the key file is missing, unreadable or empty, or both key variables are set, the Inspector **refuses to read or write the secrets file** rather than falling back to plaintext, and says why in the log and in the settings dialogs' footer. Everything else about the store (selection order, location, permissions) is under [Where secrets are stored](/docs/2026-07-28/tools/inspector/configuration#where-secrets-are-stored).

### Health checks and other modes

The image's `HEALTHCHECK` probes the web UI at the address `HOST` binds, over `https` when `INSPECTOR_TLS_KEY_PATH` and `INSPECTOR_TLS_CERT_PATH` are set. `--cli` and `--tui` have no web server, so the probe detects those modes from the container's arguments and reports healthy while they run. An external orchestrator (a Kubernetes probe, a Compose `healthcheck`) can call `GET /healthz` on the web port, which needs no token and returns only `{"status":"ok"}`.

`<target>` below is an [ad-hoc target](/docs/2026-07-28/tools/inspector/configuration#ad-hoc-targets): a positional stdio command, or `--server-url <url> --transport http`.

```bash theme={null}
docker run --rm ghcr.io/modelcontextprotocol/inspector --cli <target> --method tools/list
```

> [!WARNING]
>
> **If you remap the published port, set `ALLOWED_ORIGINS`.** With `-p
>     127.0.0.1:8080:6274` the browser's origin becomes `http://localhost:8080`,
> which no longer matches the in-container port, and connects will `403`. Either
> run `-e CLIENT_PORT=8080 -p 127.0.0.1:8080:8080`, or set `-e
>     ALLOWED_ORIGINS=http://localhost:8080,http://127.0.0.1:8080`.

## Hosting on a network

The Inspector binds `127.0.0.1` by default and its backend spawns processes, so treat exposing it to a network as a deliberate decision.

The Inspector refuses to bind the **wildcard** all-interfaces addresses (`0.0.0.0`, `::`, and every equivalent spelling) unless you set `DANGEROUSLY_BIND_ALL_INTERFACES=true`. Binding a **specific** address is allowed with no opt-in, because that's one deliberate exposure rather than every interface at once, which is the shape DNS-rebinding attacks target.

| Goal | What to do |
| - | - |
| **Reach it from another machine on the LAN** | `HOST=192.168.1.50`. The default origin allow-list follows the bind host, so `http://192.168.1.50:6274` is accepted with no further config. |
| **Behind TLS or a reverse proxy** | The browser's `Origin` becomes the public origin, which won't match the bind host. Set `ALLOWED_ORIGINS=https://inspector.example.com`, and for MCP Apps set `MCP_SANDBOX_FULL_ADDRESS` (see below). If the proxy rewrites `Host` to a name that is not in `ALLOWED_ORIGINS`, also set `MCP_INSPECTOR_ALLOWED_HOSTS=inspector.example.com` (or `.example.com` for a domain and its subdomains), or the backend answers `403`. Without a proxy, `INSPECTOR_TLS_KEY_PATH` and `INSPECTOR_TLS_CERT_PATH` serve the UI itself over `https`. |
| **Wildcard bind (containers)** | Set `DANGEROUSLY_BIND_ALL_INTERFACES=true`. Loopback access still works out of the box; reaching it at a non-loopback address needs `ALLOWED_ORIGINS`. |

> [!WARNING]
>
> `ALLOWED_ORIGINS` **replaces** the default list rather than merging with it. List every origin you'll browse from, including the loopback forms you want to keep:
>
> ```
> ALLOWED_ORIGINS=http://localhost:6274,http://127.0.0.1:6274,http://192.168.1.50:6274
> ```
>
> Each entry must include the scheme; a scheme-less value is dropped with a warning. A blank value does **not** disable the check; it falls back to the default. There is no knob to turn origin validation off.

Three further caveats when going off loopback:

* **MCP Apps need their sandbox port reachable too.** It's a separate listener (`6275` by default, set with `MCP_SANDBOX_PORT`), so expose or forward it alongside the web port.
* **Behind TLS or a reverse proxy, give MCP Apps their public addresses.** By default the sandbox is advertised as `http://<bind host>:6275`, which an `https://` page blocks as mixed content. Set `MCP_SANDBOX_FULL_ADDRESS` (for example `https://inspector-sandbox.example.com/sandbox`) and, for apps that declare `_meta.ui.domain`, `MCP_APP_ORIGIN_FULL_ADDRESS` (for example `https://inspector-apps.example.com`). Each needs its own hostname or port; an address that shares the Inspector's origin is refused.
* **MCP Apps can't render at a bare IPv6 literal.** A bracketed IPv6 literal isn't a valid CSP host-source, so browse at a name or an IPv4 address.

Whatever the shape: keep authentication on. Do not set `DANGEROUSLY_OMIT_AUTH` on anything reachable by anyone but you. The reasoning is under [Security](/docs/2026-07-28/tools/inspector/security#the-web-backend-and-its-api-token).

## Keeping a connection open with mcpdo

When an exploration spans many calls (a multi-step flow over one session, a log you watch, an agent using a server's tools mid-session), reconnecting for every `--cli` invocation gets in the way. [mcpdo](/docs/2026-07-28/tools/inspector/mcpdo) holds the connection for you:

```bash theme={null}
mcpdo connect my-server
mcpdo @my-server tools/call --task start_job size:=large   # task-augmented on a legacy connection, blocks until the task finishes
mcpdo @my-server tools/call get_job_report
mcpdo @my-server logging/tail          # long-lived; Ctrl-C to stop
mcpdo disconnect my-server
```

A connection runs one call at a time, so commands against the same connection from other shells wait their turn.

The daemon that holds the connection starts automatically and exits about a minute after the last connection closes. After you upgrade the Inspector, a daemon still running from the previous release is refused with `daemon_version_mismatch`; run `mcpdo daemon stop` and the next command starts a fresh one. Read [The mcpdo connection daemon](/docs/2026-07-28/tools/inspector/security#the-mcpdo-connection-daemon) before using it on a shared machine.

## Development workflow

A loop that works well in practice:

**1. Start with the CLI**

`--method initialize` confirms the server starts, handshakes, and reports
the capabilities you expect, in one second, with a machine-readable answer.
Most "it doesn't work" turns out to be here.

**2. Move to the web client for exploration**

Schema-driven forms, rendered results, and the Protocol tab beside them make
it fast to find the case where a tool misbehaves.

**3. Test the edges**

Invalid inputs, missing required prompt arguments, concurrent calls, and,
for HTTP servers, both protocol eras. Verify the *errors* are as intentional
as the successes.

**4. Lock it in with the CLI**

Turn what you found into a CI assertion: pipe the CLI's `--format json`
output to `jq -e` with `--stored-auth-only`, so a missing token fails fast
instead of starting interactive OAuth. See [Verify a server in
CI](/docs/2026-07-28/tools/inspector/cli#verify-a-server-in-ci) for the full
command.