# Security
Source: https://modelcontextprotocol.io/docs/2026-07-28/tools/inspector/security

The Inspector's threat model in one place, covering the web backend, Docker, secret storage, stdio servers, and the mcpdo daemon

The Inspector is a developer tool that holds real credentials and starts real processes. This page gathers everything it protects, what it trusts, and where the boundaries sit, so you can decide which setup fits your machine. The configuration and recipe pages link here rather than repeating the reasoning.

The short version:

* **The web backend can spawn processes.** Its API token is what stands between that capability and anything else that can reach the port.
* **Secrets go to the OS keychain when there is one.** Without one, they go to a file that is **plaintext unless you supply a key**, and that fallback happens automatically.
* **stdio servers run as you.** Anything the Inspector can read, a server it starts can usually read too.
* **The mcpdo daemon is a long-lived process holding live connections**, guarded by a token and same-user file permissions.
* **A server under test is untrusted input.** What it sends is escaped, sandboxed or bounded, and the OAuth requests it can steer are kept away from cloud metadata services.

> [!NOTE]
>
> These notes describe v2. The 1.x line receives security fixes only, until it
> reaches end of life on **January 1, 2027**. See the Inspector's [security
> policy](https://github.com/modelcontextprotocol/inspector/blob/main/SECURITY.md).

## The web backend and its API token

The web client is a browser app backed by a Node server that owns the MCP connections. That server can start stdio processes on request, so every `/api/*` route requires a per-launch bearer token (`x-mcp-remote-auth: Bearer <token>`). How the browser obtains it is described under [The session token](/docs/2026-07-28/tools/inspector/web#the-session-token).

What the token does and does not protect:

* **The token is the real guard for non-browser clients.** The origin allow-list (`ALLOWED_ORIGINS`) stops other web pages from driving the backend, but a request that arrives with **no** `Origin` header (curl, a script, any non-browser client) skips that check entirely. A `Host` header allow-list runs ahead of every route, including `GET /`, and answers `403` to a request whose `Host` is not a loopback name, an IP literal, the bind host, an `ALLOWED_ORIGINS` hostname, or an entry of `MCP_INSPECTOR_ALLOWED_HOSTS`, so a DNS-rebinding page cannot load the page and read the token (see [Host binding and origins](/docs/2026-07-28/tools/inspector/web#host-binding-and-origins)).
* **`GET /` discloses the token.** The backend injects it into the served HTML so that a reload or a bookmark keeps working. Anyone who can load the page can therefore read the token, which is why the bind address matters more than the token's value. Pinning your own `MCP_INSPECTOR_API_TOKEN` does not change this, since a custom token is disclosed exactly like a generated one.
* **`DANGEROUSLY_OMIT_AUTH=true` removes the guard completely.** Anything that can reach the port can then spawn processes as you and use any OAuth token the Inspector holds. Only `true` or `1` turns auth off; any other value, including `false`, keeps it on.
* **Only `/api/*` is gated.** The page itself, its static assets and `GET /healthz` are served without the token. `/healthz` returns only `{"status":"ok"}`, for container and orchestrator probes.

### Where the backend listens

The backend binds `127.0.0.1` by default. Binding every interface (`0.0.0.0`, `::` and equivalent spellings) is refused unless you set `DANGEROUSLY_BIND_ALL_INTERFACES=true`. Binding one specific address is allowed without that opt-in, because it is one deliberate exposure rather than all of them at once. See [Hosting on a network](/docs/2026-07-28/tools/inspector/recipes#hosting-on-a-network).

> [!WARNING]
>
> Never combine `DANGEROUSLY_OMIT_AUTH` with a non-loopback bind. If you need
> the Inspector reachable by others, put a real access-control boundary in front
> of it: an authenticating reverse proxy, an SSH tunnel, or a private network.

## Docker

The [Docker image](/docs/2026-07-28/tools/inspector/recipes#docker) is built to be small and predictable: its `node:22-slim` base is pinned by digest, dependency install scripts never run, [`tini`](https://github.com/krallin/tini) runs as PID 1 to reap the processes stdio servers leave behind, and the Inspector runs as the non-root `node` user, which can write only its home directory, while the installed package stays owned by `root`.

It changes two things about the picture above.

### Publish the port on loopback only

Inside the container the Inspector must bind `0.0.0.0` to be reachable through `-p`, so the image sets `DANGEROUSLY_BIND_ALL_INTERFACES=true`. That opt-in governs the **container's** interfaces, not the host's. Which host interfaces see the Inspector is decided by how you publish the port:

| Publish flag | Reachable from |
| - | - |
| `-p 127.0.0.1:6274:6274` | This machine only. |
| `-p 6274:6274` (bare) | **Every host interface**, so your whole network. |

A bare `-p` puts a process-spawning backend, and the page that discloses its token, on your local network. Keep the `127.0.0.1:` prefix on every published port (`6274`, and `6275` / `6278` if you publish the MCP Apps listeners).

### The data volume puts secrets on disk

A container has no OS keychain. Without a volume on `/home/node/.mcp-inspector`, secrets stay **in memory** for the session and are lost when the container exits. Mounting that volume to keep your server list also switches secrets to a `secrets.json` file on the volume, and that file is **plaintext unless you supply a key**. It is then readable by root and every member of the host's `docker` group (which is equivalent to root), and by anyone who obtains a backup, snapshot or copy of the volume.

Supply the key as a file with `MCP_INSPECTOR_SECRET_KEY_FILE` (a Docker or Compose secret) rather than as an environment variable: a key passed with `-e MCP_INSPECTOR_SECRET_KEY=…` is visible to anyone who can run `docker inspect` or `docker exec`. The recipe shows both forms.

## Secret storage

The Inspector keeps credentials out of `mcp.json`, `client.json` and `oauth.json` so that sharing, committing or syncing those files does not leak them. These are stored as secrets:

* acquired OAuth tokens (access, refresh and ID tokens), subject to [`MCP_INSPECTOR_PERSIST_TOKENS`](/docs/2026-07-28/tools/inspector/configuration#secret-store-variables), and IdP session tokens from enterprise-managed authorization;
* each server's OAuth client secret, and the enterprise IdP client secret;
* dynamically registered client secrets and their registration access tokens;
* each stdio server's `env:` values.

**`headers` are not secrets.** They are saved in `mcp.json` exactly as written, so a header that carries a credential (an API key, a static `Authorization` value) stays in the file.

How the store is selected, and how to change it, is under [Where secrets are stored](/docs/2026-07-28/tools/inspector/configuration#where-secrets-are-stored). This section covers the risks.

### The automatic plaintext fallback

> [!WARNING]
>
> On a host where the OS keychain cannot be reached (Linux without libsecret or a running Secret Service, a headless server or SSH session with no D-Bus session, Android/Termux), the Inspector **automatically** stores secrets in `~/.mcp-inspector/secrets.json`. You do not have to ask for it, and unless you supply a key that file is **unencrypted**.
>
> The only signs are a warning on stderr when the store is selected and a footer in the web client's settings dialogs.

Treat that as a risk, not just a configuration fact. The file is written with mode `0600`, which keeps out other non-root users and nothing else. To close it, do one of the following:

* get a keychain back (install libsecret and run a Secret Service such as `gnome-keyring`, or run inside a desktop session);
* encrypt the file with a generated key in `MCP_INSPECTOR_SECRET_KEY_FILE`;
* or set `MCP_INSPECTOR_SECRET_STORE=memory` and re-enter secrets each session.

### What the file store protects against

The file store exists for machines without a keychain, and it is weaker than one. Treat keeping secrets in it, **even encrypted**, as a moderate risk.

**Without a key (plaintext, mode `0600`):**

| Threat | Protected? |
| - | - |
| Other non-root users on the machine, while the mode holds | Yes |
| Root, and on a container host every member of the `docker` group | No |
| Anyone with a copy of the file: a backup, a snapshot, a synced home directory, a commit | No |
| Any program running as your user, including the stdio servers the Inspector starts | No |

**With a key (AES-256-GCM, key stretched with scrypt against a per-write random salt):**

| Threat | Protected? |
| - | - |
| The file leaking on its own (a backup, snapshot, copy or commit), provided the key is high-entropy and did not leak with it | Yes |
| Anyone who can read the key where it lives | No |
| Root on the host, or the `docker` group: they can read the file, the key, or the process memory holding decrypted values | No |
| Code running as the same user | No |
| A weak passphrase: anyone holding the file can guess offline, quickly, because the scrypt cost is kept low for per-save derivation | No |

Where the key lives decides the second row. With `MCP_INSPECTOR_SECRET_KEY`, the key is in the Inspector's environment, readable through `/proc/<pid>/environ` by the same user or root, through `docker inspect` / `docker exec` for a container, and wherever you stored it for launching (a shell profile, an `.env` file, a Compose file). `MCP_INSPECTOR_SECRET_KEY_FILE` narrows that to whoever can read the key file, but the Inspector has to read it, so the same user can too. If the key sits beside the secrets file, in the same backup, volume or repository, encryption buys nothing.

In short, encryption turns "the file leaked" into "the file **and** the key leaked". It does not help against anyone who already has root, or the Inspector's own user, on the machine or in the container. When that is not acceptable, use a keychain or the memory store.

Two failure modes are deliberately loud rather than silent:

* If the key file is missing, unreadable or empty, if `MCP_INSPECTOR_SECRET_KEY_FILE` is set to an empty value, or if both key variables are set, the store **refuses to read or write** rather than falling back to plaintext.
* If the passphrase changes or is lost, the existing file can no longer be decrypted. The Inspector reads it as empty and **refuses to overwrite it**, so restore the passphrase, or delete the file and re-enter the values.

## Servers under test are untrusted input

The Inspector exists to connect to servers you have not vetted, so it treats what they send as hostile.

* **OAuth requests cannot be pointed at cloud metadata.** A server names the URLs used for OAuth discovery, registration, token exchange and revocation, so every Node client and the web backend send that traffic through a destination guard. It allows `http` and `https` only, and refuses link-local and metadata addresses: `169.254.0.0/16`, the metadata services outside it (`100.100.100.200`, `192.0.0.192`), their IPv4-mapped and NAT64 IPv6 forms, `fe80::/10` and `fd00:ec2::254`. Loopback, private (RFC 1918) and CGNAT addresses stay reachable, because local and LAN servers are legitimate targets. Each redirect hop is re-checked, a hop to another origin keeps only content-negotiation headers, and the address checked is the address connected to, so a DNS-rebinding name cannot switch between the two. The same guard covers [Server Card](/docs/2026-07-28/tools/inspector/web#server-cards) and AI Catalog requests, which the web client sends through its backend. The one exception is the hosting checks' **CORS (this browser)** probe, which the page sends itself so that the browser's own CORS policy is what gets tested. It never covers the MCP endpoint you configured. Behind `HTTPS_PROXY` the proxy resolves hostnames, so keeping metadata out of reach is its job.
* **Terminal output is escaped.** The CLI, mcpdo and the TUI show control characters in anything a server sends (names, descriptions, results, resources and error messages) as visible escapes, so a server cannot drive your terminal with escape sequences.
* **MCP Apps stay inside their sandbox.** An app's frame is held to a policy built from the CSP grants it was approved for: if it starts to navigate away from the document the host loaded, the Inspector closes the relay, removes the frame and says why. An app's `tools/call` for a tool that the server does not list, or whose `_meta.ui.visibility` excludes `"app"`, is refused with JSON-RPC `-32602` before it reaches the server.
* **URL elicitations open only `http` and `https` URLs.** Any other scheme is refused, with the reason shown.
* **A Server Card is advisory.** Where a card disagrees with the live connection, the live value wins and the difference is shown. Plain HTTP and private hosts are allowed, because local and LAN servers are legitimate targets, but a card's `extensionsInfo` is used only when the card came over HTTPS from the remote URL's own origin with no cross-origin redirect. Inline catalog entries never qualify. Anything else is shown as untrusted and never acted on, and a card reached through a redirect names every origin it passed through.
* **Secrets a card asks for stay masked.** When importing from a card or a pasted `server.json`, a header or URL variable the remote declares secret is a masked field, and its value is masked in the URL and header preview. In the CLI, a value the card declares secret is masked in `--server-card` input errors and in the error envelope of any later failure, wherever it sits in the URL. A successful method's output isn't masked.
* **Imported `server.json` launches are reviewed first.** The web client shows the exact command and every environment-variable value before saving, flags runtime-control variables such as `NODE_OPTIONS` and `npm_config_registry`, and requires confirmation. A package with an invalid environment-variable name or unsafe tokens is rejected.
* **Server-sized work is bounded.** Schema patterns from a server are checked with a linear-time matcher under per-pattern and per-schema limits, and one beyond them is reported as unverified. Pretty-printing in the content viewer is capped, and a payload over 256 KiB is shown unformatted. The Network log caps the body it records for a streamed response, so a server streaming without end cannot exhaust the web backend's memory.
* **Credentials in the Network tab are masked, not removed.** The log keeps values as sent, and credential headers and bodies show as `••••••••` behind a **Reveal** toggle.

## stdio servers run as you

A stdio MCP server is a process the Inspector starts with your user's privileges, exactly as any MCP host would.

* **Environment:** the Inspector does not pass its own environment through. A stdio server gets a short allowlist (`HOME`, `LOGNAME`, `PATH`, `SHELL`, `TERM`, `USER` on macOS and Linux) plus its configured `env:`. So a key in `MCP_INSPECTOR_SECRET_KEY` is not handed to it directly.
* **But it is the same user.** A server can open `secrets.json` itself, read `oauth.json` and your catalog, and usually read the Inspector's environment through `/proc/<pid>/environ`. The environment allowlist is hygiene, not isolation.

Only connect stdio servers you would trust with these secrets. To isolate one you don't, wrap its command in a container, for example `docker run -i --rm --network none <image>` as the stdio command. HTTP and SSE servers run no local code, so they need no process isolation.

## The mcpdo connection daemon

[mcpdo](/docs/2026-07-28/tools/inspector/mcpdo) keeps connections open between commands by handing them to a background daemon, `mcpdod`. It is started **automatically** the first time a command needs it (`mcpdo connect`, or any command against a connection). There is no separate "start the daemon" step to opt into. This section describes what that process exposes.

### How clients reach it, and who else can

| Platform | Endpoint |
| - | - |
| macOS / Linux | A Unix socket, `mcpdod.sock`, inside the daemon directory (default `~/.mcp-inspector`). |
| Windows | A named pipe, `\\.\pipe\mcp-conn-<hash>`, derived from the daemon directory. No directory permissions surround it, so the token is the guard. |

There is **no TCP port**, so nothing off the machine can reach the daemon. On Unix, the daemon directory is created, or tightened if it already exists, to mode `0700`, owned by you, and must be a real directory rather than a symlink. The socket and lock file inside it are `0600`. Other non-root users therefore cannot reach the socket. Root, and any process running as you, can.

The directory is chosen in this order: `MCP_INSPECTOR_DAEMON_DIR`, then `MCP_STORAGE_DIR`, then `~/.mcp-inspector`. A socket path longer than the platform's limit (about 104 bytes on macOS, 108 on Linux) is refused up front with an error naming the variable to shorten.

### How it authenticates commands

Every request must carry a bearer token. There is no unauthenticated request path.

* **Shared mode (the default):** the `mcpdo` command that starts the daemon generates a random 256-bit token and passes it to the daemon in its environment. The daemon publishes it to `mcpdod.token` (mode `0600`) in the daemon directory, so that any `mcpdo` command run by the same user can read it. Filesystem permissions on that file are the trust boundary, which is the same same-user boundary the socket has.
* **Private mode:** `eval "$(mcpdo private)"` creates a fresh `0700` directory under `$TMPDIR/mcp-conn-<uid>/` and exports `MCP_INSPECTOR_DAEMON_DIR` and `MCP_INSPECTOR_DAEMON_TOKEN` into that shell, so the shell gets its own daemon and its own connections. The parent `mcp-conn-<uid>` directory is checked for ownership and symlinks before use, because `$TMPDIR` can be shared.

Tokens are compared in constant time. A request line larger than 1 MiB is rejected. A command presenting the wrong token to a live daemon fails loudly. It never replaces that daemon.

The check runs both ways. Before sending anything, every `mcpdo` command makes the daemon prove it holds the same token (a `hello` challenge on each connection), so a process impersonating the daemon on its socket or pipe receives no credentials. A daemon from another Inspector release is refused with `daemon_version_mismatch`; stop it with `mcpdo daemon stop`. One from a release that predates the challenge fails it with `daemon_unverified`, and `mcpdo daemon stop` cannot reach it either, so end it with `pkill mcpdod` (Task Manager on Windows).

> [!NOTE]
>
> Private mode separates connections and daemon state between shells. It is
> **not** a security boundary against other processes running as your user:
> anything with your UID that learns the daemon directory can read its token.
> For a hard boundary, use a separate user account or a container.

### What it holds in memory

For as long as it runs, the daemon holds, for each open connection:

* the live MCP connection, and for stdio servers the child process, started with the daemon as its parent;
* the connection's resolved configuration, including stdio `env:` values pulled from the secret store;
* the OAuth tokens in use for HTTP connections, which it also re-reads from the store to re-dial a dropped transport;
* any elicitation a non-interactive command left parked, until it is answered or expires after 10 minutes.

The daemon is started with the environment of the `mcpdo` command that spawned it. It inherits that shell's variables (including `MCP_INSPECTOR_SECRET_KEY`, if set there, and its own IPC token in `MCP_INSPECTOR_DAEMON_TOKEN`) and keeps them for its whole lifetime, even after you change them in your shell. stdio servers it starts still receive only the allowlist above plus their `env:`, snapshotted from the shell that ran `mcpdo connect`.

On a keychain-less host, mcpdo never uses the memory store as its automatic fallback. Its front-end commands and the daemon are separate processes, so a per-process store could not carry a token from one to the other. mcpdo uses the **shared `secrets.json` file** instead, with the same plaintext-unless-keyed caveat as above. `MCP_INSPECTOR_SECRET_STORE=memory` set explicitly still wins. mcpdo prints the store warning once per `connect` rather than on every command.

### Lifetime

* **Start:** on the first command that needs it. If two start at once, an `O_EXCL` lock (`mcpdod.lock`) lets exactly one win. The lock left by a dead daemon is reclaimed, and a live daemon is never taken over.
* **Stop:** `mcpdo daemon stop`, or `SIGINT` / `SIGTERM`. It also exits by itself about **60 seconds after its last connection closes**. There is no maximum lifetime: while any connection is open, the daemon stays up.
* **On a clean stop:** new work is refused, in-flight requests get a short grace period, every connection is closed, and the socket, token file and lock are removed.
* **On a crash:** every connection it held is gone, and stdio servers lose their stdin, which normally ends them. Stored OAuth tokens and secrets are unaffected. The next `mcpdo` command starts a fresh daemon, which clears the stale socket, reclaims the lock and writes a new token. Connections must be re-established with `mcpdo connect`.

Find a stray daemon with `pgrep mcpdod`. It sets its process title to `mcpdod`.

### What it writes to disk

All in the daemon directory, which is `0700`:

| File | Mode | Contents |
| - | - | - |
| `mcpdod.sock` | `0600` | The IPC socket (Unix only). |
| `mcpdod.lock` | `0600` | The single-instance lock, holding the daemon's pid. |
| `mcpdod.token` | `0600` | The IPC bearer token. Written at start, removed at clean shutdown. |
| `mcpdod.log` | `0600` | The daemon's stderr, recreated on each start. Startup failures and the secret-store warning land here. |

The daemon writes OAuth state and secrets through the same `oauth.json` and secret store as the other clients, so everything under [Secret storage](#secret-storage) applies to it unchanged.