# TUI client
Source: https://modelcontextprotocol.io/docs/2026-07-28/tools/inspector/tui

The terminal MCP Inspector: navigation, tabs, and keyboard reference

The TUI is the Inspector's terminal interface, with the same interactive exploration of tools, resources, and prompts as the web client. Use it on a remote host over SSH, in a locked-down environment, or when you prefer to stay in the terminal.

```bash theme={null}
npx @modelcontextprotocol/inspector --tui node build/index.js   # with an ad-hoc stdio server
```

![](https://mintcdn.com/mcp/gk28X8wi_tbRYzej/images/inspector/tui-tools.png?fit=max\&auto=format\&n=gk28X8wi_tbRYzej\&q=85\&s=5d11d64f4b98df8c26e7ac048f38576f)

The TUI connected to a server, on the Tools tab, showing a tool's input schema.

## Choosing servers

Unlike the CLI, the TUI has no `--server <name>` flag for picking one entry: it reads its servers from a catalog or config file, loads every server in it, and lets you pick from an on-screen list:

```bash theme={null}
mcp-inspector --tui --catalog mcp.json   # writable catalog, seeded empty if missing
mcp-inspector --tui --config mcp.json    # read-only session, errors if absent
```

With neither `--catalog` nor `--config`, and no [ad-hoc target](/docs/2026-07-28/tools/inspector/configuration#ad-hoc-targets), it uses the default writable catalog `~/.mcp-inspector/mcp.json`. See [Configuration and flags](/docs/2026-07-28/tools/inspector/configuration).

The TUI also takes the [shared server-selection flags](/docs/2026-07-28/tools/inspector/configuration#shared-server-selection-flags) (`--server-url`, `--transport`, `--header`, `-e`, `--cwd`) plus `--protocol-era` for an ad-hoc server, and the [OAuth client flags](/docs/2026-07-28/tools/inspector/configuration#cli-and-tui-oauth-client-flags) (`--client-id`, `--client-secret`, `--client-metadata-url`, `--client-config`, `--callback-url`).

## Tabs

| Tab | Key | What it shows |
| - | - | - |
| **Info** | `i` | Server configuration (credential headers and URL query tokens masked), name, version and instructions, plus the roots the client advertises (press `e` to edit them). |
| **Auth** | `a` | OAuth state for the selected HTTP or SSE server, including the access token's decoded claims, a **Clear OAuth State** action (`s`), which also disconnects a live connection, and a **Use DPoP** toggle (`x`). |
| **Resources** | `r` | Browse and read resources. |
| **Subscriptions** | `u` | Subscribe to and unsubscribe from resources (servers that support resource subscriptions). |
| **Prompts** | `m` | List prompts and render them with arguments. |
| **Skills** | `k` | List a server's skills and verify their digests and frontmatter (servers that declare the skills extension). |
| **Tools** | `t` | View tools and execute them with form-like inputs. |
| **Tasks** | `s` | List tasks, fetch their results, cancel them, and clear finished ones (servers that support Tasks). |
| **Events** | `e` | List a server's event types, subscribe by poll or push, and read each subscription's status and occurrence log (servers that offer the Events extension). |
| **Protocol** | `p` | JSON-RPC request/response/notification history. |
| **Network** | `n` | HTTP traffic for SSE and [Streamable HTTP](/specification/2026-07-28/basic/transports) servers. |
| **Console** | `o` | `stderr` from a connected stdio server process. |

The accelerators avoid collisions rather than always taking the first letter: **P**rotocol takes `p` so Pro**m**pts takes `m`, and **C**onsole takes `o` because `c` is the global Connect action. Ta**s**ks takes `s`, its only free letter, so Subscriptions takes `u` and Skills takes `k`. Two letters are also local actions: `s` clears OAuth state while the Auth pane is focused, and `e` edits roots while the Info pane is focused, so neither switches tabs there. `c` refreshes the Server Card while the Info pane of a connected server is focused; it connects only a disconnected server, so the two never collide.

For a connected HTTP or SSE server, the Info tab also shows the server's [Server Card](/docs/2026-07-28/tools/inspector/web#the-card-of-a-connected-server): its source, the trust of each `extensionsInfo` entry, and every difference from the live connection. The Network tab labels Server Card and AI Catalog requests `DISC`.

Auth, Network, and Console appear only for the transports they apply to; Subscriptions, Skills, Tasks, and Events appear only once a connected server supports them. Events also needs a modern-era connection (set `protocolEra: "modern"` on the server's entry), since the extension exists only on the 2026-07-28 protocol and later.

Everything the TUI shows from a server (names, descriptions, results, resources, error messages) has its terminal control characters escaped as visible text, so a server can't rewrite your terminal.

## Tools and forms

**Enter** on a tool opens a form built from its input schema. An array-of-choices argument (`type: "array"` with `items.enum`) is a multi-select: press **Enter** to open it, **Up**/**Down** to move, **Space** to toggle each value, and **Enter** to save. Its `minItems` and `maxItems` are shown while you edit and checked before the call is sent.

A tool whose schema has a portability problem is flagged in the list (red `!` for a construct a shipping client refuses, yellow `?` for one handled unevenly), and the details pane lists each finding with a suggested fix.

## Sampling and elicitation requests

The TUI advertises `sampling` and both elicitation modes (`form` and `url`). A server request that arrives while a call is in flight opens a full-screen dialog, one request at a time:

* **Sampling** (`sampling/createMessage`) shows the messages, system prompt and token budget above a response form (text, model, stop reason). Submitting the form approves it.
* **Form elicitation** renders the requested schema with the same form as a tool, multi-select fields included. Submitting it accepts.
* **URL elicitation** shows the message and URL: `o` opens it in the browser (http and https only), **Enter** reports it done, `d` declines and **Esc** cancels.

In a sampling or form dialog, **Esc** opens a one-line prompt (`r` rejects a sampling request; `d` declines or `c` cancels an elicitation), and any other key returns to the form without losing what you typed.

## Navigation

| Key | Action |
| - | - |
| `Tab` / `Shift+Tab` | Move focus: server list → tab bar → list → details |
| `Left` / `Right` arrows (tab bar focused), or a tab's letter | Switch tabs |
| `Up` / `Down` arrows | Select a server, move through a list, or scroll details, depending on which pane has focus |
| `Enter` | Select an item, execute a tool, or fetch a resource |
| `c` | Connect to the selected server |
| `d` | Disconnect |
| `/` | Filter the current list (`Enter` keeps the filter, `Esc` clears it) |
| `+` | Open the details pane full screen |
| `y` / `w` | In a details dialog: copy the value, or save it to a file (`w` also saves a tool's result) |
| `?` | Show or hide the keybinding help |
| `Esc` or `Ctrl+C` | Exit (`Esc` closes an open dialog first) |

Press **`?`** whenever no dialog is open for the full keybinding reference, including the keys specific to the active tab.

## Authorizing an HTTP server

1. Select an HTTP or SSE server and press **`c`** to connect.
2. If the server requires authorization, the TUI starts OAuth automatically and opens the authorization URL in a browser.
3. When the browser redirect lands on the TUI's loopback listener, the connection finishes on its own, with no second **`c`**.
4. Use the **Auth** tab to inspect the resulting OAuth state, or to clear it. It shows the access token's decoded claims (issuer, audience, subject, scopes, issued-at, and expiry relative to now; the signature isn't verified), or for an opaque token the `scope` and `expires_in` from the token response. Clearing also revokes the grant at the authorization server when it advertises a revocation endpoint; set `oauth.revokeOnClear: false` on the server entry to skip that.

Press **`x`** on the Auth tab to toggle **Use DPoP** for the selected server, which sender-constrains its tokens with [DPoP](https://datatracker.ietf.org/doc/html/rfc9449). It starts from the entry's `oauth.dpop` setting, applies on the next connect, and lasts for this session only (the catalog isn't written).

The TUI's callback listener defaults to `http://127.0.0.1:6276/oauth/callback`. The port is fixed on purpose: a pre-registered (static) OAuth client, a [Client ID Metadata Document (CIMD)](/specification/2026-07-28/basic/authorization/client-registration#client-id-metadata-documents), or an enterprise-managed IdP all need a redirect URI known in advance. Register that URI once and it works across sessions. On a remote host where your browser is on another machine, forward the callback port so the redirect reaches this listener; see [Callback URLs](/docs/2026-07-28/tools/inspector/authorization#callback-urls).

The trade-off is that only one TUI OAuth flow can hold the port at a time; a second concurrent flow fails with `EADDRINUSE`. To override it, pass `--callback-url` or set `MCP_OAUTH_CALLBACK_URL`: use a different fixed port per instance, or `http://127.0.0.1:0/oauth/callback` for an OS-assigned ephemeral port when your authorization server registers redirect URIs dynamically.

> [!WARNING]
>
> Redirect URIs must match **exactly** what you registered. `localhost` and
> `127.0.0.1` are different URIs as far as an authorization server is concerned.

Per-server OAuth fields in the catalog (static client id/secret, scopes, the enterprise-managed flag) are applied automatically. Install-wide settings (CIMD, enterprise IdP) come from `~/.mcp-inspector/storage/client.json`, the same file the web client's **Client Settings** dialog writes. Point at a different one with `--client-config` or `MCP_CLIENT_CONFIG_PATH`.

See [Authorization](/docs/2026-07-28/tools/inspector/authorization) for the full picture.

![](https://mintcdn.com/mcp/gk28X8wi_tbRYzej/images/inspector/tui-auth.png?fit=max\&auto=format\&n=gk28X8wi_tbRYzej\&q=85\&s=2e5ef574e80e81c4b49fa2ef0eac0528)

The Auth tab. It shows the same OAuth fields as the web client's Connection Info or, before any authorization has happened, says there is no OAuth information yet.

## Requirements

The TUI needs a real TTY with raw-mode support. It will not run usefully in a headless CI job; use the [CLI](/docs/2026-07-28/tools/inspector/cli) there.