# Web client
Source: https://modelcontextprotocol.io/docs/2026-07-28/tools/inspector/web

A tab-by-tab walkthrough of the graphical MCP Inspector

The web client is the Inspector's richest surface: a single-page app backed by a small Node server that owns the actual MCP connections. It is the default mode, so `npx @modelcontextprotocol/inspector` with no mode flag lands here.

```bash theme={null}
npx @modelcontextprotocol/inspector                       # empty, add servers in the UI
npx @modelcontextprotocol/inspector node build/index.js   # with an ad-hoc stdio server
npx @modelcontextprotocol/inspector --catalog ./mcp.json  # with a catalog file
```

## The session token

The Node server behind the web client guards every `/api/*` route with a per-launch token, because it can spawn processes on your machine. The launcher prints a URL containing that token: **open that URL**, and don't type `localhost:6274` from memory.

The browser recovers the token from three places, in priority order:

1. `window.__INSPECTOR_API_TOKEN__`, injected into `index.html` on every page load. This is what makes a bare-URL reload or a bookmark keep working.
2. A `?MCP_INSPECTOR_API_TOKEN=...` query string, the form used in that printed URL.
3. `sessionStorage`, as a backstop.

Set the `MCP_INSPECTOR_API_TOKEN` environment variable to pin a known token (useful for scripted launches), or set `DANGEROUSLY_OMIT_AUTH=true` to disable the check entirely, but only on a machine where nothing else can reach the port. Both are described under [Web backend environment variables](/docs/2026-07-28/tools/inspector/configuration#web-backend-environment-variables). What the token does and does not protect is described under [Security](/docs/2026-07-28/tools/inspector/security#the-web-backend-and-its-api-token).

## Dev mode

`--dev` is a **web-only** flag. It runs the Vite dev server instead of serving the pre-built bundle, which matters if you're working on the Inspector itself:

```bash theme={null}
mcp-inspector --web --dev
```

Production `--web` serves a built bundle. In the published package that bundle always ships; in a fresh source checkout it doesn't, so the runner builds it on demand the first time you launch.

## The tab bar

| Tab | Shown when | What it does |
| - | - | - |
| **Servers** | Always | The server list: add, edit, import, connect, and open per-server settings. |
| **Apps** | The server exposes MCP App tools | Renders a tool's UI in a sandboxed frame. |
| **Tools** | `tools` capability | Browse schemas, fill arguments, call, inspect results. |
| **Prompts** | `prompts` capability | List prompts, supply arguments, preview generated messages. |
| **Resources** | `resources` capability | Browse, read, and subscribe to resources. |
| **Skills** | The server declares the Skills extension (SEP-2640), in either era | Browse and fetch the server's skills. |
| **Events** | A modern-era connection to a server that declares the Events extension | Subscribe to the server's event types and watch occurrences arrive. |
| **Tasks** | `capabilities.tasks` (legacy era) or the tasks extension (modern era) | Track long-running tool calls. |
| **Logs** | `logging` capability | Server `notifications/message` output, plus the era-appropriate level control. |
| **Protocol** | Always | The JSON-RPC transcript: requests, responses, notifications. |
| **Network** | HTTP / SSE servers | The raw HTTP view: status, headers, bodies. |
| **Console** | stdio servers | The server process's `stderr`. |

**Network** and **Console** never appear together. Legacy and modern eras are described in [Protocol eras](/docs/2026-07-28/tools/inspector/protocol-eras).

![](https://mintcdn.com/mcp/gk28X8wi_tbRYzej/images/inspector/web-tab-bar.png?fit=max\&auto=format\&n=gk28X8wi_tbRYzej\&q=85\&s=04bb61c4a45ff12e8337c701e195c386)

The tab bar on a connected server. Which tabs appear depends on the capabilities the server reported.

### The monitoring sidebar

**Tasks**, **Logs**, **Protocol**, **Network**, and **Console** form a *monitor group*. Pin the group and they leave the tab bar and move into a resizable right-hand column, so you can watch traffic while working in Tools or Resources. Drag the column's edge to resize it, from 480 to 720 pixels wide; the upper bound shrinks on narrower windows so the main area keeps at least 768 pixels. The column width and the selected monitor tab persist across reloads.

In the sidebar each panel keeps a compact filter in its header and moves its sort, **Refresh**, **Clear** and **Export** actions into a **More actions** overflow menu.

![](https://mintcdn.com/mcp/pUebPdrb6PY5_mfH/images/inspector/web-monitor-sidebar.png?fit=max\&auto=format\&n=pUebPdrb6PY5_mfH\&q=85\&s=2ced9eeefa020be53fe4fe957b7d07c6)

The monitoring sidebar pinned beside the Tools screen and dragged to its full width, with the tool call's request and response expanded in the Protocol stream.

## Active sessions

The web backend holds each connection open as a session, and a session can outlive the tab that opened it. When a tab closes or reloads, the backend keeps the session for 60 seconds, so that a reload or an OAuth redirect can pick it back up, and then closes it, ending a stdio server process with it. **Active Sessions** lists every session the backend holds, from every tab, so you can find one that outlived its tab, or one whose server crashed, and end it without restarting the Inspector.

Open it with the **Active sessions** button in the header, just left of **Client settings**.

![](https://mintcdn.com/mcp/wLu3KAa2YGoA7yJe/images/inspector/web-active-sessions-button.png?fit=max\&auto=format\&n=wLu3KAa2YGoA7yJe\&q=85\&s=5291d737091f15eccad9ada04689ba75)

The Active sessions button, the network icon in the header beside the Client settings button.

Each row shows the server and its session ID, the transport, the status, when the session was created, when a tab was last attached to it (`now`, or `never`), and how many events are queued for a tab to collect.

| Status | Meaning |
| - | - |
| **This tab** | The session this tab is using. It also shows **Attached**. |
| **Attached** | A tab is connected to the session now. |
| **Detached** | No tab is attached. Events queue until a tab reattaches or the backend closes it. |
| **Closed** | The session's transport has died, such as a stdio server process that exited or crashed. |

![](https://mintcdn.com/mcp/wLu3KAa2YGoA7yJe/images/inspector/web-active-sessions.png?fit=max\&auto=format\&n=wLu3KAa2YGoA7yJe\&q=85\&s=8e635a422faaefb526729b731c15fe51)

Sessions from a closed tab, another open tab, a browser that never opened its stream, a crashed server, and this tab.

**Terminate** closes the session's connection, which ends its stdio server process, and drops it from the list. A tab still attached to it is told that the connection was terminated. The refresh button re-reads the list, and **New tab** opens another Inspector tab with its own session.

![](https://mintcdn.com/mcp/wLu3KAa2YGoA7yJe/images/inspector/web-active-sessions-terminated.png?fit=max\&auto=format\&n=wLu3KAa2YGoA7yJe\&q=85\&s=04363e9b2e14a3fa92e01e5ecc89390b)

The same list after terminating the session the other open tab was using.

### One held connection per tab

A browser allows only six HTTP/1.1 connections per host, shared by every tab of that origin, so each Inspector tab holds exactly **one** open event stream to the backend and routes every session it opens onto it. Enough tabs can still use up the browser's pool, and the browser then queues requests rather than failing them. A tab that detects this opens Active Sessions with a **Browser connection limit reached** warning: it cannot operate properly until another Inspector tab is closed. The warning clears once the queued request completes.

The list and the terminate action are backend routes, `GET /api/mcp/sessions` and `DELETE /api/mcp/sessions/<id>`, and like every other `/api` route they require the [session token](#the-session-token).

## Servers

The Servers screen is the entry point. A server row carries its transport, its connection state, and a control that opens its per-server settings.

Where that list comes from, and whether it's editable, depends on how you launched:

| Launch | Server list | Editable? |
| - | - | - |
| `mcp-inspector --web` | The default catalog `~/.mcp-inspector/mcp.json`, seeded on first launch | Yes |
| `--catalog <path>` | That file, seeded with the sample servers if missing | Yes |
| `--config <path>` | That file, read-only (never written or seeded) | No |
| `--server-url <url>` or a positional command | One ad-hoc server, held in memory | No |

On a first launch the web client seeds the catalog with three sample servers: a filesystem server scoped to `/tmp`, the canonical "everything" reference server, and the MCP org's hosted example server (Streamable HTTP, with OAuth via dynamic client registration). See [Configuration and flags](/docs/2026-07-28/tools/inspector/configuration) for the full rules, including why the CLI and TUI seed an empty catalog instead.

### Server Settings

* **Protocol Era**: `legacy` / `auto` / `modern`. See [Protocol eras](/docs/2026-07-28/tools/inspector/protocol-eras).
* **Log Level per Request**: the level a modern-era connection stamps on each outgoing request by default, or `off` to opt out (see [Logging](/docs/2026-07-28/tools/inspector/protocol-eras#logging)).
* **Advertised Extensions**: which extensions the Inspector declares in `capabilities.extensions`. A debugging knob: a server may legitimately change what it registers based on what you advertise. Uncheck the Tasks extension and reconnect against the `test-servers/configs/advertised-extensions-http.json` fixture (setup in [Reproducing each era locally](/docs/2026-07-28/tools/inspector/protocol-eras#reproducing-each-era-locally)) to watch a tool disappear.
* **Roots**: the roots advertised via the `roots` client capability. `@modelcontextprotocol/server-filesystem`, for instance, calls `roots/list` to learn its allowed directories.
* **Headers**, **timeouts**, and **OAuth** fields. Headers are saved in the catalog as written; OAuth client secrets and stdio `env:` values go to the [secret store](/docs/2026-07-28/tools/inspector/configuration#where-secrets-are-stored).
* **OAuth Settings**: client ID and secret, a read-only **Redirect URI** to copy into a pre-registered client (it follows the origin you opened the Inspector at and the [callback path](#client-settings)), **Scopes** (space-separated), **Request refresh token**, **Send scope on token refresh**, **Skip issuer metadata validation** (only for a trusted authorization server known to publish a non-matching issuer, such as Microsoft Entra ID's multi-tenant endpoints), **Use DPoP (sender-constrained tokens)**, **Revoke tokens on clear**, additional authorization parameters, authorization and token URL overrides, and **Insufficient-scope response**, which decides whether a `403 insufficient_scope` triggers [step-up](/docs/2026-07-28/tools/inspector/authorization#mid-session-re-authorization) or surfaces the error. **Enterprise-managed authorization** routes the connection through the enterprise IdP set up in [Client Settings](#client-settings) instead of an interactive login, and adds a **Resource AS Client Private Key** and a **Resource AS Expected Issuer** to pin. **Clear stored OAuth state** removes the server's tokens and client registration.
* **Fetch Lists One Page at a Time**: when off, list results are auto-aggregated across pages on connect; when on, each list loads page 1 only with a **Load next page** control and an *N pages loaded* status. Reproduce with `test-servers/configs/pagination-http.json`, which paginates 12 tools, resources, and prompts into three pages each.

A footer at the bottom of **Server Settings**, **Client Settings** and the **Add / Edit / Clone server** dialogs names the secret store in use, so you see it where you type a secret. It turns into a warning when secrets are memory-only (lost on restart), in an unencrypted file, in a file with loose permissions, or in a file that can't be read.

![](https://mintcdn.com/mcp/gk28X8wi_tbRYzej/images/inspector/web-server-settings.png?fit=max\&auto=format\&n=gk28X8wi_tbRYzej\&q=85\&s=d42be09ee8de7e45e58a8ff1a444ba52)

Server Settings with Advertised Extensions expanded. Unchecking one changes what the Inspector declares at connect.

### Clearing OAuth state

A server with stored OAuth credentials offers **Clear OAuth** in two one-click places: an icon in the header, to the right of the disconnect button, and a button on its card in the server list, whether it is connected or not. Both ask for confirmation, because clearing deletes the stored tokens and client registration, revokes the grant unless **Revoke tokens on clear** is off, and ends a live session. The next connect runs a fresh authorization flow.

### Client Settings

**Client settings** in the header holds install-level configuration, saved to `client.json` (the IdP client secret goes to the secret store) and shared by every server:

* **Enterprise-Managed Authorization**: the enterprise IdP's **Issuer**, **IdP Client ID**, and **IdP Client Secret**. Servers opt in from their own OAuth Settings. See [Authorization](/docs/2026-07-28/tools/inspector/authorization).
* **OAuth Client ID Metadata Document**: a URL the Inspector uses as its client ID with authorization servers that support CIMD.
* **OAuth Redirect**: the **Callback path** the authorization server redirects back to, for a client registration that lists a path other than the default `/oauth/callback`. The resulting redirect URI is shown beneath it.
* **Webhook receiver (Events)**: the public address of the Inspector's [webhook receiver](#events). This one is not saved: it lasts for the life of the process.

## Server Cards

A [Server Card](/seps/2127-mcp-server-cards) (SEP-2127, `io.modelcontextprotocol/server-card`) is a static JSON document, served as `application/mcp-server-card+json`, that describes a remote MCP server well enough to connect to it before any protocol exchange. It gives the server's name and version and one or more remotes. Each remote has a URL that may contain `{var}` templates, the headers and variables it needs, and the protocol versions it supports. A server publishes its card at `<mcp-url>/server-card`, and a domain can list several in an AI Catalog at `/.well-known/ai-catalog.json`.

Since Inspector 2.21.0 the web client imports a server from its card, shows a connected server's card beside the live connection, and checks how a card is hosted. A card is advisory: wherever it disagrees with the live connection, the live value wins.

### Importing from a card

**Add Servers → Import from Server Card…** takes one input, **Card URL, MCP server URL, or domain**:

* **A URL** is fetched as a card. If it isn't one, the reserved location `<url>/server-card` is tried once, and the validation results say which URL answered.
* **A bare domain** (`example.com`) is looked up at `https://example.com/.well-known/ai-catalog.json`. A URL ending in `/.well-known/ai-catalog.json` is read as a catalog too, so a local server's `http://localhost:3000/.well-known/ai-catalog.json` works.

**Fetch** is a split button: its arrow switches it to **Check**, which runs the [hosting checks](#hosting-checks) instead of importing. **Check** takes a card URL, a catalog URL, or a domain. It checks a URL exactly as given, without trying `<url>/server-card`, so enter the card's URL rather than the MCP server's. The button is enabled once the field holds a target the selected action accepts.

![](https://mintcdn.com/mcp/1alp9lkPYlAPszE-/images/inspector/web-server-card-fetch.png?fit=max\&auto=format\&n=1alp9lkPYlAPszE-\&q=85\&s=9c80c3683539ae36a8abbef0de8f59ea)

The first step, with an MCP server URL entered. Fetch looks the card up at that URL, then at its reserved /server-card location.

From a catalog you pick one server:

* **Origins:** each row says where the server is **Listed by** and where it is **Hosted by**, with an **Other domain** badge when the two differ.
* **Duplicates:** entries describing the same remote URL are shown once.
* **Broken entries:** an entry whose card can't be fetched or validated stays in the list, disabled, with the reason.
* **No connection yet:** nothing connects from the picker. **Continue** only opens the next step.

![](https://mintcdn.com/mcp/1alp9lkPYlAPszE-/images/inspector/web-server-card-catalog.png?fit=max\&auto=format\&n=1alp9lkPYlAPszE-\&q=85\&s=5c47aa1c06b2563a950416a8512ee9bc)

The AI Catalog picker: one row per remote, with where it is listed and where it is hosted. The second entry's card answers 404, so it can't be chosen.

Then configure the remote. The step is one set of collapsible sections, in order: **Validation**, **Remote** (when the card offers several), the remote's inputs, **What will be saved**, **Server name** and **Card JSON**. Each input the remote declares becomes a field under **URL Variables** or **Headers**:

| The card declares | The form shows |
| - | - |
| `isRequired` | `*` after the label. **Add Server** stays disabled until the field is filled. |
| `isSecret` | A masked field with a reveal toggle. The value is masked in the preview too. |
| `choices` | A select limited to them. |
| `default` | The field, pre-filled. |
| A fixed `value` | The header as read-only text, marked "(fixed by the card)". |
| `format` number/boolean | A number input or a switch, converted to the string form the remote expects. |

**What will be saved** previews the URL and headers exactly as they will be saved and sent. **Validation** reports the schema check, the URL that answered, and warnings such as a card fetched over plain HTTP, with a count of each kind in its header. When **Add Server** is disabled, the reason is shown beside it. **Server name** defaults to an id derived from the card's name, or to the next free one (`weather-2`) when a server already has that id. **Card JSON** shows the raw card, with a copy button.

The server is saved as an ordinary Streamable HTTP or SSE entry with its URL and headers. The one card-specific thing kept is where the card came from, the `serverCard` field of the [catalog](/docs/2026-07-28/tools/inspector/configuration#catalog-file-format), so the card can be found again. The card itself is never stored.

If you already have the card JSON, paste it into **Import from registry config** (the first step links to it), which configures its remotes the same way. **Check**, on the first step's split button, runs the [hosting checks](#hosting-checks) on what you typed without connecting.

![](https://mintcdn.com/mcp/1alp9lkPYlAPszE-/images/inspector/web-server-card-import.png?fit=max\&auto=format\&n=1alp9lkPYlAPszE-\&q=85\&s=85bef6d6769f0e8450d6493976887d39)

Configuring a card's remote. The region choice and the secret API key are form fields, the fixed header is read-only, and the preview shows the URL and headers that will be saved, with the secret masked.

### The card of a connected server

For a Streamable HTTP or SSE connection, **Connection Info**, whose sections are all collapsible, has a **Server Card** section, with **Run hosting checks** and **Refresh** at its top. The card comes from the source saved at import or, failing that, from the reserved `<server URL>/server-card`. The **Source** line says which, where the card came from (same origin, or every origin a redirect passed through), whether it was fetched over HTTPS, when, and its `ETag`.

First, a table lists every **difference from the live connection**. The live value is authoritative. Below it are the card's source, name, title, version, description, remotes and extensions info. The comparisons are:

* **Server info:** the card's `name`, `version`, `title`, `websiteUrl`, `description` and `icons` against the server's `serverInfo`. A modern server may omit `serverInfo`; those fields are then listed as "Not compared, not reported by the server" rather than graded.
* **Protocol versions:** the card's `supportedProtocolVersions` against `server/discover`'s `supportedVersions` on a modern connection, or against the negotiated version on a legacy one.
* **The remote:** the card's remote that matches the connection, whose URL with its `{var}` templates filled equals the connected URL, is compared on transport type. No matching remote is a difference of its own.

A server that doesn't publish a card (`400`, `404`, `405`, `406` or `410`) is shown neutrally, never as a warning: a card is optional. Any other status, or a card that fails validation, is shown as an error. **Card JSON** opens the raw card, and **Refresh** revalidates it. Cards are cached in memory for the card's `max-age`, revalidated with `If-None-Match`, and never polled.

![](https://mintcdn.com/mcp/1alp9lkPYlAPszE-/images/inspector/web-server-card-section.png?fit=max\&auto=format\&n=1alp9lkPYlAPszE-\&q=85\&s=2f84487d6759ba06080c6e8f3518a65e)

The Server Card section of Connection Info. The card's version and title disagree with the live server, and its Events entry is untrusted because the card came over plain HTTP.

#### Extensions info and trust

**Extensions info** lists each `extensionsInfo` entry on the card's remotes with a badge.

* **Trusted:** the card came over HTTPS from the remote URL's own origin, with no cross-origin redirect. Only a trusted entry is ever used, as the [Events webhook receiver](#events) uses signing keys.
* **Untrusted,** with the reason: "Card fetched over HTTP", "Card hosted on another origin", "Redirected from another origin", "Inline catalog entry", or "Remote URL has unfilled variables". An untrusted entry is shown for information and never used.

An entry never enables or hides a feature: whether a server supports an extension is still decided by the capabilities it negotiates.

### Hosting checks

**Run hosting checks** (in the Connection Info section) or **Check** (on the import dialog's split button) opens **Server Card Hosting Checks**: a per-check report on how a card, or a domain's AI Catalog and the first 20 cards it lists, is served. Cards beyond the first 20 are reported as skipped. The grading follows the ext-server-card discovery guidance and, where that leaves a choice, the `sep-2127-server-card` conformance scenario.

| Group | Checks |
| - | - |
| **Document** | Reachable (a 2xx on a plain `GET`; `400`, `404`, `405`, `406` and `410` mean no card is offered and skip the rest), Schema, Media type, HTTPS |
| **CORS preflight** | An `OPTIONS` request with an `Origin`: Status, `Allow-Origin`, `Allow-Methods`, `Allow-Headers` |
| **CORS on GET** | A `GET` with an `Origin`: `Allow-Origin`, and `Expose-Headers` including `ETag` |
| **CORS (this browser)** | A real `fetch` from the Inspector page: whether the card is readable, and whether the page can read its `ETag` |
| **Caching** | `Cache-Control` (`public, max-age=3600`), an `ETag`, and a `304` on revalidation with `If-None-Match` |
| **Consistency** | The [differences from the live connection](#the-card-of-a-connected-server). Skipped when nothing is connected. |

CORS is checked twice because the backend's probes can read every header and say exactly what is missing, but only a browser enforces CORS, so the browser probe is the ground truth. Failures are graded as requirements, such as a schema error or a missing CORS header. Warnings, such as a wrong media type, plain HTTP or a different `Cache-Control`, are recommendations the host missed. The checks sit in a **Checks** section whose header totals them, and **Requests** lists every request the run made. The same checks, without the browser group, run from the CLI's [`server-card/check`](/docs/2026-07-28/tools/inspector/cli#server-cards).

![](https://mintcdn.com/mcp/1alp9lkPYlAPszE-/images/inspector/web-server-card-checks.png?fit=max\&auto=format\&n=1alp9lkPYlAPszE-\&q=85\&s=186cbf59b5278ab23db6f1190b7e9448)

Hosting checks for a connected server's card. Plain HTTP and the two differences from the live server are warnings; every CORS and caching check passes.

## Tools

Select a tool to see its description, its input schema rendered as a form, and its annotations. Fill the form and call it; the result renders below with structured content, embedded resources, and images handled natively.

On modern-era servers this screen also shows mirrored `Mcp-Param-*` headers, excluded tools, and distinct `-32602` error panels, all covered in [Protocol eras](/docs/2026-07-28/tools/inspector/protocol-eras#tools-mirrored-headers-and-excluded-tools).

![](https://mintcdn.com/mcp/wLu3KAa2YGoA7yJe/images/inspector/web-tools.png?fit=max\&auto=format\&n=wLu3KAa2YGoA7yJe\&q=85\&s=2a49f6d49cec4fba8d693bd87692ad9b)

A selected tool's input schema rendered as a form, with its required city and units arguments filled in, ready to execute or load test.

### Run history

Each call you make is kept in a **History** panel below the form and result, up to 20 runs per tool, with its outcome, time, and duration. The history belongs to the session: disconnecting or switching servers clears it. Expand a run to see the arguments sent and the full result envelope. **Re-run** loads that run's arguments back into the form and sends them again. Tick two runs and choose **Compare** to see a diff of their arguments and results.

When the screen is too narrow to show the form and the result side by side, the result moves under the form. The Events screen stacks its columns the same way.

### Load testing

A tool's **Load test** button, beside **Execute Tool**, opens a panel that calls the tool, or a pasted scenario, repeatedly and concurrently over this tab's connection, then shows a latency and error-rate summary. See [Load testing](/docs/2026-07-28/tools/inspector/load-testing#in-the-web-client).

## Resources

Lists resources and resource templates with their MIME types and descriptions, reads content on selection, and offers **Subscribe** on servers that support subscriptions. The subscription mechanics differ by era; see [Resource subscriptions](/docs/2026-07-28/tools/inspector/protocol-eras#resource-subscriptions).

![](https://mintcdn.com/mcp/gk28X8wi_tbRYzej/images/inspector/web-resources.png?fit=max\&auto=format\&n=gk28X8wi_tbRYzej\&q=85\&s=1a94ea452e1ef8aaf2c9f486ed810b28)

A resource read, with an active subscription listed below the resource list.

## Prompts

Lists prompt templates with their arguments, and renders the generated messages for the arguments you supply, which is the fastest way to confirm a prompt produces what you intended.

![](https://mintcdn.com/mcp/gk28X8wi_tbRYzej/images/inspector/web-prompts.png?fit=max\&auto=format\&n=gk28X8wi_tbRYzej\&q=85\&s=81b16312b1adff5601622a72444b0f92)

A prompt rendered with the arguments supplied.

## Events

The Events tab inspects a server's [Events extension](/extensions/events/overview) (`io.modelcontextprotocol/events`). It appears only on a modern-era connection to a server that declares the extension, because the client never sends `events/*` on a legacy connection.

* **Event types**: the `events/list` result, with each type's description and the delivery modes it supports. Types excluded for invalid `x-mcp-header` annotations are listed with the reason.
* **Subscribe form**: the type's input and payload schemas, the headers its requests carry, an argument form, a delivery-mode picker (poll, push, or webhook) limited to the type's modes, and the mode's options. When the form matches a running subscription, **Subscribe** becomes **Unsubscribe**.
* **Subscriptions**: one card per subscription with its mode and state, the current cursor, and tallies of events, gaps, errors, reconnects, duplicates, and invalid payloads. **Stop**, **Resume**, and **Remove** control it, and **Filter Log** narrows the log to it.
* **Occurrences**: newest first, each payload shown as inert JSON text with a payload-schema validation badge, interleaved with gap, error, reconnect, and termination markers.

For **webhook** delivery the Inspector generates the signing secret (**Copy** and **Regenerate**; it is masked everywhere it is shown, including the Protocol and Network tabs) and can receive deliveries itself at `POST /webhooks/events` on the UI port. A server only delivers to a public `https` address, so run a tunnel to the UI port (`ngrok http 127.0.0.1:6274`, or `cloudflared tunnel --url http://127.0.0.1:6274`) and give its URL with `--webhook-public-address` or `MCP_WEBHOOK_PUBLIC_ADDRESS`, or in **Client Settings → Webhook receiver (Events)**. The subscribe form's **Use the Inspector's receiver** then fills in the callback. Until a public address is set, the form shows **Set a public address…** instead. Changing the address does not move existing subscriptions; unsubscribe and subscribe again.

A server can also sign each delivery with ed25519 (a `v1a,` signature) and publish the public keys in its [Server Card](#server-cards), under `extensionsInfo["io.modelcontextprotocol/events"].webhooks`. With **Use the Inspector's receiver**, the subscribe form shows the keys (by `kid`) and any egress IP ranges when the card is [trusted](#extensions-info-and-trust), or says why they aren't used. Each delivery to the receiver then carries a badge in the occurrence log: **v1a verified**, **v1a failed**, **v1a absent**, or **v1a not checked**. The badge is informational: the `v1,` HMAC over the Inspector's secret stays the authority, so a delivery is never refused on its `v1a,` result, and egress ranges are shown but not enforced.

> [!WARNING]
>
> A tunnel forwards the whole port. With the default settings and `--web`, a
> request arriving under the tunnel's hostname reaches only the webhook receiver
> and `/healthz`. Don't add the tunnel's hostname to
> `MCP_INSPECTOR_ALLOWED_HOSTS` or `ALLOWED_ORIGINS`, which would serve the page
> and its API token to anyone with the URL, and don't use `--dev` behind a
> tunnel.

## Apps

[MCP Apps](/extensions/apps/overview) are tools that carry UI. The Apps tab renders one in a sandboxed iframe served from a **separate port**, exercises the `ui/*` bridge, and shows the view's `ui/message` submissions and its `notifications/message` logs in panels below the frame.

* The sandbox listens on its own port, `6275` by default (set it with `MCP_SANDBOX_PORT`). An app whose UI resource declares `_meta.ui.domain` has its document served from a third listener, the app origin, on `6278` by default (`MCP_APP_ORIGIN_PORT`). Expose or forward both along with the web port.
* The sandbox is gated by a `frame-ancestors` CSP, and a bracketed IPv6 literal is not a valid CSP host-source, so browse the Inspector at `localhost`, `127.0.0.1`, a hostname, or a LAN IPv4, **not** at a bare `http://[::1]:...`.
* By default the sandbox URL is plain `http` on the bind address, so an `https://` Inspector page blocks the frame as mixed content. That applies whether the page is `https` through a proxy or through `INSPECTOR_TLS_KEY_PATH` and `INSPECTOR_TLS_CERT_PATH`, which cover the UI listener only. Behind a TLS reverse proxy, set `MCP_SANDBOX_FULL_ADDRESS` (and `MCP_APP_ORIGIN_FULL_ADDRESS`) to the public `https://` address the browser reaches each listener at. Neither may share an origin with the Inspector UI; a value that does is ignored with a warning.

The host enforces the app's grants. A view's `tools/call` for a tool whose `_meta.ui.visibility` excludes `"app"`, or that the server does not list, is refused with `-32602` before it reaches the server. A frame that tries to navigate away from the document the host loaded is removed, and the host shows why.

See [Recipes](/docs/2026-07-28/tools/inspector/recipes#reviewing-an-mcp-app) for the CLI-first automated review flow.

![](https://mintcdn.com/mcp/gk28X8wi_tbRYzej/images/inspector/web-apps.png?fit=max\&auto=format\&n=gk28X8wi_tbRYzej\&q=85\&s=bd311848514f7d251640012986abfc4d)

An MCP App rendered in its sandboxed frame, with the app's own logs below it.

## Protocol, Network, and Console

The three tabs show the same traffic at different levels of detail:

* **Protocol**: the JSON-RPC transcript. Requests paired with responses, notifications inline, [MRTR](/docs/2026-07-28/tools/inspector/protocol-eras#multi-round-tool-results-mrtr) rounds grouped as one conversation, and spec errors rendered by class.
* **Network**: the HTTP layer, for SSE and Streamable HTTP servers. Status codes, request and response headers, and bodies. On modern connections the standardized `Mcp-*` headers are highlighted and sentinel values decoded. Server Card and AI Catalog requests are listed under their own `discovery` category, beside `auth` and `transport`.
* **Console**: the connected stdio server process's `stderr`, which is where most stdio servers put their own diagnostics.

Credential values in Network headers and bodies are shown as `••••••••` behind a **Reveal** toggle, per body and per headers table; the log itself keeps them as sent. **Export** writes redacted copies. A URL's credential query parameters, webhook signing secrets, and truncated JSON bodies are removed when the entry is captured, so they cannot be revealed. Protocol and Console otherwise show traffic as sent. Entries can be cleared or exported.

![](https://mintcdn.com/mcp/gk28X8wi_tbRYzej/images/inspector/web-protocol.png?fit=max\&auto=format\&n=gk28X8wi_tbRYzej\&q=85\&s=f31338c83a389c5588f11c0d5b2b97ed)

The Protocol tab with an entry expanded, showing the full JSON-RPC exchange.

## Deep links

A driver (a script, a CI harness, or the CLI's [`--print-handoff`](/docs/2026-07-28/tools/inspector/authorization#handing-off-from-the-web-client-to-the-cli)) can reach a *connected* Inspector with a single navigation:

```
http://127.0.0.1:6274/?serverUrl=<url>&transport=http|sse&autoConnect=<token>
```

| Parameter | Meaning |
| - | - |
| `serverUrl` | The MCP server URL. Restricted to `http:` / `https:`; a crafted `javascript:` or `file:` value is rejected. |
| `transport` | `http` (default) or `sse`. |
| `autoConnect` | **Required CSRF gate.** Must equal the per-launch session token, which only whatever started the server knows. |

Three further parameters land you on a *rendered app*: `openApp=<toolName>` names the tool, `appArgs=<base64url(JSON)>` supplies its arguments (merged over the tool's schema defaults), and `autoOpen=<token>` fires the tool call automatically. Because `autoOpen` fires a call, it carries the same mandatory token gate as `autoConnect`.

## Host binding and origins

By default the Inspector binds `127.0.0.1` and accepts requests only from the loopback origins for its port. Treat both defaults as security boundaries, since the backend spawns processes on your machine.

A `Host` header allow-list runs ahead of every route, including `GET /`. A request is answered `403` unless its `Host` is `localhost` or a `*.localhost` name, an IPv4 or bracketed IPv6 literal, the bind host, the hostname of an `ALLOWED_ORIGINS` entry, or an entry of `MCP_INSPECTOR_ALLOWED_HOSTS`. The port is not compared. A same-origin `GET /` carries no `Origin` header, so the origin allow-list never sees it, and the `Host` check is what stops a DNS-rebinding page from loading the page and reading the token out of it.

Binding all interfaces (`HOST=0.0.0.0`) is **refused** unless you set `DANGEROUSLY_BIND_ALL_INTERFACES=true`. Binding a *specific* non-loopback address is allowed with no opt-in, since that's a single deliberate exposure rather than every interface at once.

See the [Hosting on a network](/docs/2026-07-28/tools/inspector/recipes#hosting-on-a-network) recipe for the full matrix, and [Configuration](/docs/2026-07-28/tools/inspector/configuration#web-backend-environment-variables) for the variables.